Loading

Account research

A one-page brief on what changed and where you fit.

10 minSalesClaude Cowork
Loading

Set up

Try a plugin

The Sales plugin ships with /account-research and other prospecting skills as a starting point, already structured to pull CRM history, public signals, and notes into a single page. If your admin manages plugins and it's not available yet, skip this step. The prompt below works without it.

SalesProspect, craft outreach, and build deal strategy faster. Prep for calls, manage your pipeline, and write personalized messaging that moves deals forward.
Add
/account-researchResearch a company or person and get actionable sales intel.
Open in Claude
/call-prepPrepare for a sales call with account context, attendee research, and suggested agenda.
Open in Claude

Connect your tools

Claude is more powerful when it works directly with your systems. You control permissions and access. Learn about tool access.

Add a connector for each tool you want Claude to use.

Salesforce
Connect
Google Drive
Connect
ApolloOptional
Pull firmographics, contacts, and recent signals so the brief opens with who is in the room.
Connect

Set your working folder

Drag the files you'll use (your last call notes, the saved 10-K, any internal account docs) into one folder on your machine, then point Claude at it. Claude reads from it and writes the finished brief back to it. If you research accounts regularly, create a project from that folder so your notes, instructions, and memory stay attached.

Accounts / Northwind
last-call-notes.docxMar 12, 202614 KB
northwind-10K-FY25.pdfFeb 18, 20263.1 MB
account-plan.docxJan 9, 202642 KB
In Cowork’s chat bar:Accounts / Northwind

The prompt

Copy this into Claude

Build a one-page account brief on Northwind. Pull from Salesforce, recent news, the 10-K, their exec LinkedIn posts, and our last call notes. Cover what they do, what's changed in the last quarter, where we fit, and three openers for the first call. Save it to the account folder.

Accounts / Northwind

Why this works

Prompt

List the sections you want. "What they do, what's changed, where we fit, three openers" gives Claude the page structure up front, so the brief reads like yours instead of a generic company profile.

Prompt

Set a time window. "In the last quarter" forces the research toward recent filings, hires, and news, so the openers tie to a live trigger rather than evergreen facts.

Source

Combine internal and public sources. Naming Salesforce alongside the 10-K and LinkedIn means the brief opens with where you left off, then layers public signals on top, not the other way around.

Source

Put your files in the working folder. Your last call notes and the saved 10-K sit in the working folder, so Claude reads them in place and writes the brief back next to them.

Get a better draft

Practice

Add an example to match. Drop an example you like into the folder and Claude matches your structure and voice.

Practice

Ask it to flag uncertainty. Add "flag anything you're not confident about" so you know where to look first when you review the draft.

Make Claude work for you

A plugin skill is a starting point. Customize it with your own practices and expertise, or save what you've done as a skill of your own. A few minutes of conversation and it runs with your standards from then on.

Make what we've done in this task so far into a skill, or edit the /account-research skill with my feedback.

Accounts

Make it repeatable

Run it before every prospecting block

The brief should be waiting before you open the account, not built while the prospect is on hold. Ask Claude to set up a scheduled task, or open Scheduled in the sidebar, and the customized skill works through your target list ahead of each prospecting block.

Set up a scheduled task for every Monday at 7am: run /account-research on the next five accounts in my target list and write each brief to the matching folder under Accounts.

Accounts
Scheduled taskActive
Weekly account briefs

Runs /account-research on the next five accounts in the target list and writes each brief to its account folder.

Every Monday at 7:00 AMOpen in Claude

Share with your teammates

Your customized /account-research now carries your ICP, your section order, and your opener style. Share it so every rep on the team researches accounts the same way, and managers see a consistent brief no matter who built it.

Going forward