Loading

Account tracking

Account health in green/yellow/red with this week's two moves.

10 minSalesClaude Cowork
Loading

1. Set up

Try a plugin

The Sales plugin ships with /pipeline-review and other customer success skills as a starting point, already structured to weigh usage, tickets, and sentiment into one call. If your admin manages plugins and it's not available yet, skip this step. The prompt below works without it.

SalesSkills for account research, call prep, pipeline review, and account health
Add
/pipeline-reviewScore account health from usage, tickets, NPS, and the success plan
Open in Cowork
/call-summaryCluster a folder of call transcripts into themes with counts and quotes
Open in Cowork

Connect your tools

Claude Cowork is more powerful when it works directly with your systems. You control permissions and access. Learn about tool access.

Navigate to Customize → Connectors in Cowork to set up.

Salesforce
Connect
Zendesk
Read open and recently solved tickets so the health call reflects what support is actually seeing.
Custom connector
Google Drive
Connect

Set your working folder

Drag the files you'll use (the usage export, the success plan, the latest NPS responses) into one folder on your machine, then point Cowork at it. Cowork reads from it and writes the health summary back to it. If you track this account ongoing, create a Cowork project from that folder so your health criteria, instructions, and memory stay attached.

Accounts / Northwind / health
usage-export-apr.csvApr 25, 202664 KB
success-plan.docxFeb 3, 202638 KB
nps-responses-q1.csvApr 2, 202612 KB
In Cowork’s chat bar:Accounts / Northwind / health

2. The prompt

Copy this into Claude Cowork

From the usage data, open Zendesk tickets, NPS responses, and success plan for Northwind, write the account health summary to the account folder: call it red, yellow, or green with the reason in one or two sentences, then the two actions to take this week.

Accounts / Northwind / health

Why this works

Prompt

Give a fixed set of answers. "Red, yellow, or green" makes Cowork commit to one status instead of hedging, and "with the reason" means the call is defensible when leadership asks.

Prompt

Say how many items you want. "Two actions I should take this week" keeps the output to what you'll actually do before Friday, not a backlog of everything that could help.

Source

Name the sources to weigh together. Naming usage, tickets, NPS, and the success plan together means health is weighed across product, support, sentiment, and goals, not just whichever dashboard you checked last.

Source

Include the goals to measure against. The success plan and usage export sit in the working folder, so the health call is measured against the goals you actually agreed with the customer.

Get a better draft

Practice

Add an example to match. Drop an example you like into the folder and Cowork matches your structure and voice.

Practice

Ask it to flag uncertainty. Add "flag anything you're not confident about" so you know where to look first when you review the draft.

3. Make Cowork work for you

A plugin skill is a starting point. Customize it with your own practices and expertise, or save what you've done as a skill of your own. A few minutes of conversation and it runs with your standards from then on.

Make what we've done in this task so far into a skill, or edit the /pipeline-review skill with my feedback.

Accounts

4. Make it repeatable

Run it across your book every week

Health should be tracked, not checked when something breaks. Type /schedule in the prompt, or open Scheduled in the Cowork sidebar, and the customized skill writes a fresh summary for every account in your book each week.

/schedule Every Monday at 7am, run /pipeline-review for each account in my book and write the summary to the matching health folder under Accounts. Roll up anything red into one digest at the top.

Accounts
Scheduled taskActive
Weekly account health

Runs /pipeline-review for every account in your book and writes the summary to its health folder, with red accounts rolled up into one digest.

Every Monday at 7:00 AMOpen in Cowork

5. Share with your teammates

Your customized /pipeline-review now carries your usage thresholds, your risk rules, and your summary format. Share it so every CSM scores health the same way, and the red/yellow/green means the same thing across the whole book.

Going forward