Loading

Recap your ad performance

A performance summary, recommendation on what to improve, and a deck shared in Slack.

10 minMarketingClaude Cowork
Loading

Set up

Try a plugin

The Marketing plugin ships with /performance-report and other performance-reporting skills as a starting point, already structured to compare spend, reach, and conversion across platforms and write the readout. If your admin manages plugins and it's not available yet, skip this step. The prompt below works without it.

MarketingCreate content, plan campaigns, and analyze performance across marketing channels. Maintain brand voice consistency, track competitors, and report on what’s working.
Add
/performance-reportBuild a marketing performance report with key metrics, trend analysis, wins and misses, and prioritized recommendations.
Open in Cowork
/campaign-planGenerate a full campaign brief with objectives, audience, messaging, channel strategy, content calendar, and success metrics.
Open in Cowork

Connect your tools

Claude Cowork is more powerful when it works directly with your systems. You control permissions and access. Learn about tool access.

Navigate to Customize → Connectors in Cowork to set up.

HubSpot
Pull campaign performance and attribution so the recap ties spend to pipeline.
Connect
BigQueryOptional
Query ad-platform and GA4 data from your warehouse instead of pulling exports.
Connect
Google Drive
Connect

Set your working folder

Drag the files you'll use (the platform exports, the campaign brief, last period's recap deck) into one folder on your machine, then point Cowork at it. Cowork reads from it and writes the analysis, recap deck, and artifact link back to it. If you'll report on this campaign every week, create a Cowork project from that folder so the data sources, instructions, and scheduled runs stay attached.

Campaigns / Spring-Launch / performance
google-ads-export.csvApr 26, 2026412 KB
meta-ads-export.csvApr 26, 2026288 KB
ga4-conversions.csvApr 26, 202696 KB
recap-deck-wk16.pptxApr 19, 20261.4 MB
In Cowork’s chat bar:Campaigns / Spring-Launch / performance

The prompt

Copy this into Claude Cowork

Analyze this campaign's ad performance and build the recap deck: what worked, what didn't, and what we change next time. Post a digest to the team Slack with the top three movers, and create a shared artifact I can refresh from the underlying data.

Campaigns / Spring-Launch / performance

Why this works

Prompt

Ask for what to do next, with the data behind it. "What worked, what didn't, and what we change" means the analysis ends in a recommendation, not a table.

Prompt

Set a length limit. "Top three movers" keeps the Slack post short enough that the team actually reads it.

Prompt

Ask for an output you can refresh. A shared artifact gives stakeholders one link — no re-sending decks when data updates.

Source

Put the sources in one place. Google, Meta, and GA4 exports sit in one working folder, so the analysis joins spend to conversion across platforms without you stitching CSVs.

Get a better draft

Practice

Add an example to match. Drop an example you like into the folder and Cowork matches your structure and voice.

Practice

Ask for options. Add "draft three versions with different angles" and pick the one that works best.

Make Cowork work for you

A plugin skill is a starting point. Customize it with your own practices and expertise, or save what you've done as a skill of your own. A few minutes of conversation and it runs with your standards from then on.

Make what we've done in this task so far into a skill, or edit the /performance-report skill with my feedback.

Campaigns / Spring-Launch / performance

Make it repeatable

Run it on a schedule

The performance recap is due the same morning every week. Type /schedule in the prompt, or open Scheduled in the Cowork sidebar, and the customized skill pulls fresh data, refreshes the artifact, rebuilds the deck, and posts the digest automatically.

/schedule Every Monday at 8am, run /performance-report against the connected ad platforms for this campaign, refresh the artifact, write the recap deck to the performance folder, and post the top-three digest to #paid-media.

Campaigns / Spring-Launch / performance
Scheduled taskActive
Weekly ad performance recap

Runs /performance-report against the connected ad platforms, refreshes the artifact, writes the recap deck to the performance folder, and posts the top-three digest to #paid-media.

Every Monday at 8am, weeklyOpen in Cowork

Share with your teammates

Your customized /performance-report now carries your KPI definitions, your deck template, and your artifact layout. Share it so every campaign owner reports the same way, and leadership reads one consistent recap no matter which program it came from.

Going forward