Loading

Adapt a standard textbook page to every reading level

Claude Opus 5.5 reads a single source page in detail and returns a finished file for each audience that needs it. Here, one textbook spread becomes a slide deck and reading handouts at three levels.

15 minEducationClaude Cowork
Adapt a standard textbook page to every reading level result

1. Describe the task

Claude Opus 5.5 reads a photographed or scanned page closely enough to pick up the small text, diagram labels, and captions, and produces several versions of the materials the way you describe. That applies whether it's a lesson at three reading levels, a training doc for different experience levels, onboarding guides for different roles, or customer docs for different audiences. And Opus 5.5 is stronger at producing and reviewing its own document and slide output, so the files come back more complete and correct on the first pass.

Here, a single textbook spread on plate tectonics becomes a slide deck and three reading handouts for one class period.

I've attached:

  • tectonics-textbook-p214-215.jpg (the source spread, including the diagram and sidebar)
  • state-standards-ess2.txt (the standards these need to map to)
  • my-class-roster-levels.csv (which students are at which reading level — A below grade, B at grade, C above)

From the textbook spread, build me:

  1. One slide deck (8–10 slides) covering the core ideas, with the diagram redrawn simply on its own slide
  2. Three versions of a one-page reading handout — Level A, B, C — same concepts, different vocabulary and sentence length
  3. A short exit-ticket worksheet (3 questions) that checks the standard, same questions for everyone

Keep every version on the same concepts and the same standard. List the vocabulary you simplified for Level A.

2. Give Claude context

Attach the page as a photo or scan, the standards or learning objectives it needs to map to, and your rules for each version. Opus 5.5 reads the small text and diagram labels reliably at this resolution, so the full spread works without cropping to the section you want.

Make sure the model picker is set to Opus 5.5. With file creation, the deck and handouts come back as real .pptx and .docx files.

Required context

  • The page as a photo, scan, or PDF
  • The standards or learning objectives the materials should map to
  • In the prompt, your rules for each version: how many, what changes, what stays the same

3. What Claude creates

Claude reads the page, including the diagram and any sidebar text, and builds the materials the way you described. You get a slide deck, the three reading handouts as separate .docx files, and the exit ticket — each mapped to the standard you named. A short note lists what vocabulary was simplified at each level and anything from the page that didn't fit.

Built from tectonics-textbook-p214-215.jpg, mapped to ESS2-1 and ESS2-2.

Attached: tectonics-slides.pptx (9 slides) · tectonics-reading-A.docx · tectonics-reading-B.docx · tectonics-reading-C.docx · tectonics-exit-ticket.docx

All three handouts cover: plate boundaries (convergent, divergent, transform), what drives plate motion, two surface results (mountains, trenches). Level C adds the mantle-convection sidebar; A and B leave it out.

Vocabulary simplified for Level A: lithosphere → "Earth's outer shell" · asthenosphere → "the softer layer below" · subduction → "one plate slides under another." Sentence length kept under 15 words.

Left out of all versions: the textbook's "Careers in Geology" box (not part of the standard you named).

The diagram on slide 4 is a simplified redraw — three boundary types, labeled, no extra annotation. The original's small inset map didn't reproduce clearly enough to include.

4. Follow up prompts

Continue the conversation with Claude to refine, expand, or explore further.

Add additional versions for more learners

The rules for each version are already stated, so adding a fourth is one line. Opus 5.5 keeps to your earlier rules while adding the new version.

Add a Level A-EL version: same as Level A, with a glossary box of the five key terms in both English and Spanish, and one labeled-diagram question instead of question 3.

Rebuild the deck with a different emphasis

When the slides need to lead with a different idea, ask for the reorder. The file output stays complete on the rebuild.

Rebuild the slide deck so it opens with the surface results (mountains, trenches, earthquakes) and gets to boundary types second. Keep it to 9 slides.

Set it up to repeat

Without a project, you upload the page and restate your rules in each new conversation. In a project, the rules sit in project instructions and the unit's files stay with the project. You can drag the files in, and if you use the desktop app, you can also point the project at the unit's folder so Claude reads from your computer. Write the standards and version rules into project instructions once, and every page in that unit is one short prompt away from the full set of files.

Build the deck, three reading handouts, and exit ticket for tectonics-textbook-p218-219.jpg. Use the standards and version rules in project instructions.

5. Tricks, tips, and troubleshooting

Match the model to the work

Opus models are built for tasks that need close reading and a finished file at the end, like this one. Sonnet models are the everyday choice for drafting, planning, and back-and-forth on a lesson idea. Haiku models are the quick option for a fast answer or a simple rewrite. Here, the input is a dense page image and the output is a set of documents, so Opus 5.5 is the fit.

For more than one lesson, point a project at the folder

Without a project, you repeat your instructions and attach your files in every new conversation. In a project, your standards and version rules go in the project instructions, and the unit's source pages go in the project's files. Drag the pages in, or use the desktop app to point the project at their folder. The same prompt then produces the deck and handouts for every page.

Ask Claude to list its changes alongside the output

Whenever Claude is rewriting, simplifying, or adapting something you gave it, add a line to the prompt asking for a list of what it changed and what it left out. That list is what you review. You check the decisions Claude made rather than comparing every output to the original yourself.

6. Ready to try for yourself?