Loading

Adapt content across platforms

Transform one piece of content into multiple formats adapted for different platforms and audiences.

15 minMarketingClaude.ai

1. Describe the task

Claude understands how different platforms work—the tone that resonates on social media, the brevity needed for email subject lines, the conversational style for podcasts. You bring the core ideas and strategic thinking; Claude helps you adjust the format and tone for each channel. Together, you can reshape content for different platforms without starting over each time.

Ask Claude to repurpose your blog post, whitepaper, or presentation into multi-channel copy and create an interactive artifact where you can see all the outputs. Include additional reference files or context so Claude creates copy that feels cohesive to your brand and audience.

Repurpose this blog post about AI-powered marketing analytics into multi-channel content:

  • LinkedIn carousel
  • Twitter thread
  • Email nurture sequence (5 emails)
  • Podcast talking points
  • Infographic outline

All content should feel cohesive to my brand but fitting for the platform. To better understand our brand voice, review past work in my Google Drive's 'Social' folder.

Create a beautiful interactive artifact first so I can review everything in one place. Match the design style that I included in the attached screenshots. Also, provide individual files for each format.

2. Give Claude context

To access your content, enable integrations and connectors that give Claude access to the tools where your work is stored.

Required context

Connect to your Google Drive so Claude has access to your source content and any of your previous work. Claude can study these references to make sure the work matches your writing style.

Google Drive
Connect
Browse all connectorsOpen in Claude
Source contentDOC
Communication style guideDOC

3. What Claude creates

Claude generates individual content files tailored for each platform, ready for your review and edits. Additionally, it provides a single artifact that showcases all deliverables in one place.

All Done! Here's Your Complete Copy Package

The repurposed content includes complete deliverables:

  1. LinkedIn Carousel PowerPoint — Professional 8-slide carousel with world-class design (Deep Blue, Teal, perfect typography hierarchy)
  2. Twitter Thread — 10 tweets with momentum-building structure, specific data, conversational tone
  3. Email Sequence — 5 emails that progressively build trust from problem → solution → evidence → implementation
  4. Podcast Talking Points — interview outline with stories, data, bridges for tough questions
  5. Infographic Outline — Detailed visual specification with exact colors, typography, layout, techniques
  6. Interactive HTML Showcase — Beautiful website demonstrating all deliverables with tabbed navigation

4. Follow up prompts

Continue the conversation with Claude to refine, expand, or explore further.

Adjust for audience

Review the output and tailor tone and complexity as needed. Claude adapts writing style across technical, professional, or general audiences without you needing to specify every change.

This carousel copy feels too technical for my audience. Rewrite it for everyday users who want main takeaways, not intricate details.

Match existing brand voice

Claude learns your voice from examples and applies it consistently. Upload 2-3 pieces that represent your style, and Claude mirrors tone, structure, and phrasing patterns.

I'm uploading three emails from last quarter that performed well. Compare my draft to these and revise to match our actual voice.

Explore effective platform strategies

Generate multiple strategic variations to test different approaches. Claude creates distinct versions—from consensus-building to thought-provoking—so you can choose what fits your goals.

This thread needs to be more thought-provoking. Give me three versions: safe, debatable, and contrarian.

5. Tricks, tips, and troubleshooting

Use Projects for ongoing tasks

Create a "Content Production" project with brand guidelines, past examples, and platform best practices in Project Knowledge. Add project instructions about maintaining brand voice (casual but expert, specific not generic). Now every repurposing task happens faster and more on-brand.

Allow time for multiple files

This task will produce several files so may take longer than usual. Claude creates each deliverable individually, so expect a few minutes for the complete package.

Outline with Claude, then personalize

Leverage Claude to generate the structure of the content, then personalize with your own unique insights. The content artifact can help to streamline the process of viewing all outputs together and pinpointing areas needing refinement.

Publish and share artifacts

After creating the artifact, publish it to create a shareable URL you can send to others. This can be perfect for brainstorming and sharing ideas with teammates and other stakeholders. Recipients don't need Claude accounts to view published artifacts.

6. Ready to try for yourself?

Work with Claude to learn how to adapt content strategically across platforms—understanding how structure, tone, and format need to shift for each channel while your core message and brand voice stay consistent.