Loading

Answer the ad-hoc data question

The query, the chart, and the plain-English answer.

10 minDataClaude Cowork
Loading

Set up

Try a plugin

The Data plugin ships with /write-query and other warehouse-and-BI skills as a starting point, already structured to read a data model and write queries against it. If your admin manages plugins and it's not available yet, skip this step. The prompt below works without it.

DataSkills for SQL generation, table profiling, dashboard specs, and metric narratives
Add
/write-queryRead the warehouse model, write the SQL, and answer the business question
Open in Cowork
/explore-dataProfile a table and summarize what's in it
Open in Cowork

Connect your tools

Claude Cowork is more powerful when it works directly with your systems. You control permissions and access. Learn about tool access.

Navigate to Customize → Connectors in Cowork to set up.

Databricks
Read the semantic layer and run SQL against the lakehouse so the answer comes with the query.
Connect
Microsoft 365
Pull the stakeholder's question from Teams or email and write the answer back as a reply.
Connect
SnowflakeOptional
Query the warehouse directly when the answer isn't in the semantic model yet.
Connect

Set your working folder

Drag the files you'll use (your schema export or dbt models, your metrics library, your data dictionary) into one folder and point Cowork at it. Cowork reads the model from there and writes the SQL, the result table, and the answer memo back to it. If you field ad-hoc questions regularly, create a Cowork project from that folder so your naming conventions and certified-metric list stay attached.

Analytics / EMEA-margin-question
finance-schema.sqlApr 22, 2026312 KB
metrics-library.mdMar 30, 202618 KB
data-dictionary.xlsxFeb 14, 202662 KB
In Cowork’s chat bar:Analytics / EMEA-margin-question

The prompt

Copy this into Claude Cowork

Here's the question from the business: "Why is gross margin down in EMEA this quarter?" Write the SQL to answer it, run it against the warehouse, and tell me what's driving the move. Then give me the chart spec to add to the dashboard so nobody has to ask again.

Analytics / EMEA-margin-question

Why this works

Prompt

Paste the question verbatim. Using their exact words keeps the answer aimed at what they asked, in the terms they used.

Prompt

Ask for what's driving the number. "What's driving the move" is asking for the breakdown behind the number: which segment, which change, which date.

Prompt

Ask for a reusable output. "Chart spec to add to the dashboard" is asking for something the asker can refresh themselves next time.

Source

Let the working folder supply context. SQL is written against your tables and your metric names, not invented ones.

Get a better draft

Practice

Add an example to match. Drop an example you like into the folder and Cowork matches your structure and voice.

Practice

Ask it to flag uncertainty. Add "flag anything you're not confident about" so you know where to look first when you review the draft.

Make Cowork work for you

A plugin skill is a starting point. Customize it with your own practices and expertise, or save what you've done as a skill of your own. A few minutes of conversation and it runs with your standards from then on.

Make what we've done in this task so far into a skill, or edit the /write-query skill with my feedback.

Analytics

Make it repeatable

Run it on every inbound question

The ad-hoc queue never stops. Type /schedule in the prompt, or open Scheduled in the Cowork sidebar, and the customized skill watches your analytics-requests channel and drafts the query and answer before you've even read the message.

/schedule Every hour, check #analytics-requests for new questions, run /write-query on each one, and write the draft answer to Analytics/Inbox/<thread-id>.md for me to review before it goes back.

Analytics
Scheduled taskActive
Ad-hoc analytics inbox

Hourly, reads new questions in #analytics-requests, runs /write-query against the warehouse, and writes a draft answer for review.

Every hour on weekdaysOpen in Cowork

Share with your teammates

Your customized /write-query now carries your warehouse model, your certified metrics, and your answer format. Share it so every analyst writes SQL against the same definitions, and the business gets the same number no matter who they ask.

What changes for the analytics queue