Loading

Apply a formula as you learn it

Claude builds a blank scatter right in the conversation — you place the points, drag them, watch what happens to the fit. For when you can do the calculation but don't yet have a feel for it.

15 minEducationClaude.ai
Loading

1. Describe the task

There's a gap between doing a formula and having a feel for it. You can compute correctly and still not know what one weird value will do to the answer — that sense comes from handling: moving a point, watching what changes. Claude can build a blank canvas right in the conversation. You place the points, drag any one, watch the fit respond. Quick enough to do mid-study, and when it clicks you move on.

Here a stats student can do the calculation but doesn't have a sense of why a single bad point moves the whole fit. Claude hands them a scatter to build from scratch, with toggles for residuals and influence so the distinction shows up by dragging.

I'm learning linear regression and I can do the formula but I don't get it. Can you give me something where I can mess with the data points myself and watch what happens to the line? I want to actually feel why one weird point can throw the whole thing off. Can you help me visualize?

2. Give Claude context

No files. The prompt's verbs do the work — "mess with," "watch what happens," "feel why." That language is what gets you a blank canvas to fill rather than a pre-loaded demonstration to watch.

Required context

Nothing to upload.

3. What Claude creates

Claude hands you an empty canvas. You click to place points, drag to break things, watch the line respond. Placing the outlier yourself and watching the line pull toward it is what makes the squared-distance weighting click — you've read that big misses count more, and now you can see the counting happen. The influence toggle draws a halo around whichever point the fit depends on most, which is a different question from how far off the point is. Drag one to the edge and the halo grows even when the point sits right on the line.

4. Follow up prompts

Continue the conversation with Claude to refine, expand, or explore further.

Ask Claude to show the math behind what you noticed

Something you noticed while dragging raises a question — ask for the math behind it, and Claude builds a second visual below showing the formula in action.

The influence halo grew when I moved the point sideways but barely changed when I moved it up. Show me the leverage formula and where horizontal distance shows up in it.

Ask Claude to overlay a second thing on the same canvas

Ask Claude to overlay a second thing on the canvas you built — both stay visible, and dragging shows you how they respond differently.

Overlay a robust regression on the same points I made. I want to drag the outlier and watch both lines move.

Ask Claude to turn the canvas into a prediction test

Claude generates test scatters, you predict what happens before dragging, and it tells you if your instinct was right.

Give me a few test patterns — show me a scatter and ask me to predict what one outlier will do before I drag it.

5. Tricks, tips, and troubleshooting

How you word your prompt shapes what you get

"Mess with," "watch what happens," "feel why" — that language is what gets a blank canvas. Claude reads verbs of interaction as a signal to build something you manipulate; a plain "explain" tends to produce a pre-loaded demo you watch.

Tell Claude what to adjust and it redraws

If what streams in is close but missing something — a second variable, a simpler version, a toggle for a concept the first pass skipped — say so. Claude redraws. The back-and-forth is how you get to the version that fits what you're trying to feel.

What to do with the visual next

Hover for options: copy as image drops it into your notes, Save as Artifact keeps the canvas interactive for later. Or ask Claude to write up what you now understand — the visual surfaced one gap, and putting it in words often surfaces the next.

6. Ready to try for yourself?

Try it on any formula you can do but don't yet have a feel for — regression, probability, anything where you can compute the answer but can't predict how it'll move. Describe the gap and let Claude build something to manipulate.