1. Describe the task
Claude can read through hundreds of deal notes and identify recurring themes in minutes. Using your strategic insight and refinement, you can create several competitive intelligence battlecards that reveal larger patterns and live in one spot.
Ask Claude to create a competitive dashboard for multiple competitors, with individual battlecards featuring specific talk tracks, objection handling scripts, and positioning strategies, all based on relevant information from your CRM and competitive intelligence sources.
Pull the closed-lost deals in our CRM from the last 6 months where DataGuard, BackupPro, or SecureVault appear in the competitor field. Read the deal notes for each competitor and tell me what patterns you see for each one. Search the web for their websites, G2 reviews, and recent positioning to find additional information.
Then, build a React-based competitive intelligence dashboard with a list view showing all three competitors and detailed battlecards for each. Build it like a modern analytics dashboard - clean, flat, metric-dense, with that tech meets creative minimalism. Think calculator app but for competitive intelligence.
2. Give Claude context
Claude needs details about your product, your competitor, and your typical sales scenarios to create battlecards that reflect real selling situations.
Required context
Connect your CRM, like HubSpot(opens in new tab) or Salesforce(opens in new tab), so Claude can pull your closed-lost deals automatically.
Make sure Web Search(opens in new tab) is turned on so Claude can research competitor sites and reviews. If you have the new Claude experience, there's no web search toggle. Claude searches the web when it helps.
Upload a screenshot of your website or sales materials if you want the battlecard to match your brand's colors and fonts.
3. What Claude creates
Claude produces a comprehensive battlecard structured for quick reference during sales calls, including competitive positioning, differentiation strategies, objection handling scripts, and proven talk tracks that help sales teams win more competitive deals.
I've created a competitive intelligence dashboard tracking DataGuard, BackupPro, and SecureVault based on your CRM data and competitive research.
Overview page:
- Competitor cards - Each competitor shows their win rate, trend direction, average deal size, and sales cycle at a glance
- Pattern detection - Highlighted key patterns like "Security hooks early, decisions turn on 'more customers' + 'too simple'" with frequency data
- Comparative metrics - See your win rate against each competitor side-by-side (72% vs DataGuard, 81% vs BackupPro, 68% vs SecureVault)
Center content - Tabbed sections:
- Vulnerabilities - Three major weak points with specific ask questions: "Show me day-one deployment" exposes their 12-week implementation gap
- Talk tracks - Power positioning with exact wording: "DataGuard confuses complexity with sophistication. Apple secures 2 billion devices with one button."
- Discovery questions - Trap questions in grid format: "Can you restore files in-app?" forces them to admit they'll send an engineer
- Objections - Common objections you'll hear → what to say → proof points to reference
- Positioning - How to reframe their claims: "enterprise-grade" → operational excellence, "military security" → recovery speed
Right sidebar:
- Red flags - When to walk away from a deal (no timeline, purely feature-driven decisions, zero incumbent dissatisfaction).
- Win metrics - Your success rates when using the battlecard (72% win rate, 2.4× faster close, $147K average won deal)
4. Follow up prompts
Continue the conversation with Claude to refine, expand, or explore further.
Generate training scenarios
Use the competitive intelligence to create realistic role-play scenarios for new sales team members, pulling from actual objections in your loss data.
Create three realistic sales call scenarios using actual objections from our BackupPro losses. Include the objection, our response, and likely follow-up questions.
Analyze competitive trends over time
Claude can track how competitor positioning changes quarter over quarter, helping you anticipate their next moves and adjust your strategy.
Compare our current DataGuard intelligence to the battlecard from Q2. What has changed in their positioning, and should we update our counter-messaging?
5. Tricks, tips, and troubleshooting
Combine multiple data sources for better intelligence
Connect your CRM for sales data, Google Drive for competitive research documents, and Slack for team discussions about competitor challenges. Claude finds patterns across all three sources, creating richer battlecards with more context. For example, if your Slack #sales channel mentions DataGuard's implementation delays and your CRM notes confirm it, Claude will emphasize that vulnerability.
Always verify specific facts before sharing
Claude excels at identifying patterns in your deal notes and synthesizing information across competitors. However, if the battlecard contains specific competitor pricing, feature launch dates, or customer names, always double-check those details. Instruct Claude to include citations and reference links for easy verification.
6. Ready to try for yourself?
Equip your sales team with unified competitive intelligence. Work with Claude to synthesize your market knowledge across multiple competitors into a dashboard that helps you close more deals.
