Loading

Build a custom bucket list

Turn any tracker, organizer, or goal system you've imagined into a working interactive tool. Describe what you want and watch Claude build it.

15 minPersonalClaude

1. Describe the task

Claude can build custom interactive tools tailored to your individual goals. Describe the experience and interface you want and Claude designs a custom app with the features and feel you have in mind.

Tell Claude what you want to track, organize, or build, and how you want it to look and feel.

I want to create an interactive "bucket list builder" that feels like browsing a beautiful, high-end boutique, but for life experiences instead of products.

The concept: Transform "I should make a future goals list" into something more joyful. Instead of just a normal list, I want an experience.

Design: This needs to look like a world-class iOS app. Clean, intentional graphic design. Every detail (typography, spacing, hierarchy) should feel curated and thought-through. The end result should be stunning.

Include: Experiences by category; saving certain experiences to "My List"; toggles between browsing and viewing saved items, satisfying interactions when selecting items.

Populate it with beautiful life experiences to browse. Then, add in some additional fun surprises!

2. Give Claude context

Claude can build interactive apps directly in conversation. For more sophisticated designs, giving Claude direction about the aesthetic you want produces dramatically better results.

Required context

No uploads or external tools needed.

3. What Claude creates

Claude builds a fully interactive application matching your specifications, browsable, clickable, and styled to your design standards.

I've created your bucket list builder with that high-end boutique feel. Here's what I built:

Design approach: Clean iOS-style aesthetics with SF Pro typography sensibility, generous whitespace, and subtle elevation changes on hover. The color palette stays neutral (#1C1C1E, #8E8E93, #F2F2F7) so the experience descriptions become the color, through imagination.

Features:

  • Category filtering across Wonder, Adventure, Craft, and Achievement
  • Toggle between Browse and My List views, each experience card shows timeframe and relative cost, and smooth hover states and satisfying save interactions
  • Various curated experiences from Northern Lights to Japanese tea ceremonies

Click any card to add it to your list. The saved count updates automatically. Try filtering by category, then switching to My List to see your curated collection.

Want me to adjust the styling, add more experiences, or change how the categories work?

4. Follow up prompts

Continue the conversation with Claude to refine, expand, or explore further.

Turn dreams into plans

Make the app a launchpad, not just a list. Add a button that generates a ready-to-use prompt for a future Claude conversation, pre-filled with context about the experience you want to pursue.

Add a 'Make this happen' button on each saved card. When I click it, show me a prompt I can copy into a new Claude chat. The prompt should include the experience name and my description, then ask Claude to help me research to help me accomplish it.

Receive suggestions for what's next

Embed Claude's intelligence directly in your app. Artifacts can call Claude to analyze your choices and generate fresh recommendations on the fly. This isn't static logic—it's Claude thinking inside your tool.

Add a 'Surprise me with something new' button. When I tap it, have the app send my saved experiences to Claude and ask it to suggest one I haven't considered—something that fits the patterns in what I've chosen and show Claude's reasoning.

Add animation and personalization

Motion and small personal touches make the difference between a prototype and something you want to use. Ask for intro animations, hover effects, or a setup screen that tailors the experience to you.

Add a first-time setup that asks my name and birthday. Use my name in the header and calculate my age somewhere subtle. When I mark something complete, animate the card to explode into hundreds of tiny, dissolving particles that keep the card's colors. Make it satisfying.

5. Tricks, tips, and troubleshooting

Use pictures as quick references

Upload a screenshot of an app you love. "Make it feel like this" gives Claude more to work with than describing aesthetics from scratch. You can also screenshot your artifact and circle something specific: "This part. Fix this."

Your artifact can think

Artifacts can call Claude directly—not just display static content. This means your app can analyze what you've saved, generate personalized suggestions, write custom text, or respond to what you're doing. Ask Claude to "embed AI in the app" or "have the app call Claude" when you want your tool to reason, not just display.

Reuse what works

Once you have an aesthetic you like, ask Claude to apply it elsewhere. "Use this same design system for a reading list tracker" or "Make me a gift ideas app with this exact visual style." You've already done the hard work of defining the feel.

6. Ready to try for yourself?

Create interactive tools with custom interfaces, tailored to how you like to explore and learn. Describe and refine your ideas with Claude to make tools useful for you.