1. Describe the task
In Cowork, Claude connects to your messaging, task tools, and dashboards at the same time, reading full conversation histories, surfacing discussions you weren't part of, and tying metrics to the threads behind them.
In your prompt, describe how you want the briefing structured and what counts as urgent. Claude pulls together what matters into a single briefing.
I need my morning briefing. Pull from Slack and Notion, and visit my team dashboard: https://metrics.acme-corp.com/ops-team
Structure it as:
- Urgent items from the dashboard (anything red or trending down)
- Slack threads where I'm mentioned — read the full threads for context
- Threads I'm not in but should probably know about based on my current tasks
- Tasks due this week and anything blocking them
For urgent items, pull the deeper context: who's involved, what's been discussed, what's still unresolved.
2. Give Claude context
Cowork(opens in new tab) is a workspace in Claude that connects to your tools via connectors(opens in new tab) and reads from browser tabs via Claude in Chrome(opens in new tab). It lives in the Claude Desktop(opens in new tab) app, and with remote sessions (check availability for your plan(opens in new tab)) your Cowork sessions are on web and mobile too. Add your messaging, tasks, and dashboard sources. Cowork queries them in parallel.
What to expect: After your initial prompt in Cowork, Claude may ask you questions, like which channels matter most, what timeframe to cover, or how to format the briefing. It then builds a plan you can review in the sidebar. This helps it run more independently and deliver something closer to finished.
Required context
To get started:
- Download Claude Desktop(opens in new tab) — or go to Claude.ai(opens in new tab) with remote sessions — and start a Cowork session
- Add connectors(opens in new tab) for Slack, Notion, and any other tools you want in the briefing
- Install Claude in Chrome(opens in new tab) and add it as a connector for dashboard access
3. What Claude creates
Cowork creates a structured briefing organized by priority, with cross-platform context synthesized into single items where relevant. Using the Claude in Chrome connector, Claude opens your dashboard in a new browser tab and reads it directly, pulling metrics and context alongside your Slack and Notion data.
Here's your morning briefing for January 22:
Dashboard alerts
- Pipeline velocity is down 15% this week — I found a related thread in #sales where Maria mentioned two deals slipping to next quarter.
- Support ticket volume trending up — 23% increase over the last 3 days.
Threads where you're needed
- #ops-team — Lisa tagged you about the vendor contract renewal. Related to your Notion task due Friday.
- #leadership — Discussion about headcount planning. You weren't tagged but it relates to your hiring request.
Tasks due this week
- "Finalize Q1 vendor agreements" — due Friday, blocked on budget confirmation
- "Review marketing brief" — due tomorrow
4. Follow up prompts
Continue the conversation with Claude to refine, expand, or explore further.
Go deeper on a dashboard alert
Get the full context behind a metric. Cowork pulls the related threads, tasks, and history so you understand what's driving the number.
"Tell me more about the pipeline velocity drop. Pull the full thread from #sales, any related tasks, and what's been discussed about those slipping deals."
Draft a response with full context
Move from briefing to action. Cowork drafts a reply using everything it knows about the topic — the thread history, related tasks, and your current priorities.
"Draft a response to Lisa's vendor contract thread. I want to confirm we're moving forward but need to flag the budget dependency."
Surface everything on one topic
Pull together all mentions of a project, person, or issue across sources.
"What else has been said about headcount planning? Pull from Slack, Notion, and anything on the dashboard related to hiring or team size."
5. Tricks, tips, and troubleshooting
Watch the progress panel
Cowork shows which connectors are being queried in real-time. If your briefing is taking longer than expected, you can see which platform is the bottleneck.
Iterate in the same conversation
Your first briefing request establishes context. Follow-up prompts can refine without re-querying everything.
Briefings run remotely by default
A scheduled briefing runs on Anthropic's servers (remote sessions), so it's ready even while your laptop is closed and follows you across desktop, web, and mobile.
6. Ready to try for yourself?
Connect your platforms to Cowork and start your day knowing where your attention is needed most.