Loading

Build analysis from browser charts and folder data

Pull your quarterly revenue from scattered board decks, then grab GDP and inflation data from FRED. Claude creates a comparison chart showing how your growth stacks up against the macro environment.

15 minFinanceClaude Cowork
Build analysis from browser charts and folder data result

1. Describe the task

Claude reads files from your folders and pulls live data from the web in a single conversation. Point it at a folder of board decks and a data source like FRED. It extracts the revenue figures directly, no prep needed.

Tell Claude what comparison you're making and what format you want the deliverable in. Lead with the goal: a growth comparison for a board meeting. Set a clear boundary on the data (Q1 through Q4 2025) and say what the deliverable is and where Claude should save it. Brief Claude the way you'd brief a capable colleague, with the outcome and the sources, then let it run. Claude builds the analysis and saves the finished file to your computer.

I'm preparing for our board meeting and need to show how our growth compares to the broader economy.

  • Pull our revenue figures Q1-Q4 2025 board decks
  • Using Claude in Chrome to open FRED in my browser and grab GDP growth and inflation for the same quarters.
  • Create a chart comparing our revenue growth to these economic indicators.
  • Save the chart and a summary to my desktop folder.

2. Give Claude context

When you start a task from the Claude Desktop app, Claude reads your local files through the app while it's open and connects to websites through Claude in Chrome. For this workflow, it extracts data from your PowerPoint decks and pulls live economic data from sites like FRED, then combines them into a single deliverable.

What to expect: After your initial prompt, Claude may ask you questions, like what to focus on or how to structure the output, then list its steps and mark each one done as it works. Your answers help it produce a more finished result. To review the approach first, ask Claude in your prompt to share its plan and wait for your OK.

Required context

To get started:

3. What Claude creates

Claude extracts the revenue figures from each deck and produces a comparison chart with supporting analysis. Using the Claude in Chrome connector, Claude opens FRED in a new browser tab and pulls the economic indicators directly from the site, then combines everything into a single deliverable.

I've extracted the revenue data from your four board decks and pulled economic indicators from FRED. Here's the comparison:

Your Revenue (from board decks)

  • Q1 2025: $12.4M (+18% YoY)
  • Q2 2025: $14.2M (+22% YoY)
  • Q3 2025: $15.8M (+19% YoY)
  • Q4 2025: $17.1M (+16% YoY)

Full year: $59.5M, representing 19% average quarterly growth.

Economic Context (from FRED)

  • GDP Growth: 2.1% → 2.4% → 2.2% → 1.9% (averaging 2.2%)
  • Inflation (CPI): 3.2% → 3.0% → 2.8% → 2.6% (declining trend)

The Story

Your 19% average growth significantly outpaced the 2.2% GDP growth rate. You're growing roughly 9x faster than the broader economy.

Files Created

  • Revenue-vs-Economy-Chart.png — Comparison chart ready for your deck
  • Economic-Context-Summary.md — Talking points for the board discussion

4. Follow up prompts

Continue the conversation with Claude to refine, expand, or explore further.

Compare against multiple economic indicators

Add more context in one pass. Claude pulls additional indicators from FRED and updates the chart with all of them.

"Add unemployment rate and consumer confidence to the comparison. Update the chart to show all four indicators against our revenue growth."

Extend to prior years

Show the longer trend. If you have older board decks, Claude reads those too and builds a multi-year comparison.

"I also have 2024 and 2023 board decks in the archive folder. Pull those and extend the chart to show a 3-year trend of our growth vs the economy."

Create a board-ready slide

Go straight to the deliverable. Claude creates a formatted PowerPoint slide with the chart and key takeaways.

"Create a single PowerPoint slide with the chart, the key numbers, and three bullet points I can use as talking points. Save it to my board-prep folder."

5. Tricks, tips, and troubleshooting

Claude in Chrome reads visual data

When you point Claude at a chart in your browser, it extracts the underlying numbers, not just what's labeled. This works on dashboards, reports, and data tools that don't offer easy exports.

Local files plus web data in one workflow

The combination is the point. Claude reads your scattered internal documents and pulls live web data in the same conversation, then merges them into a single output.

Everything saves to your folder

Charts, summaries, and slide decks land directly in your working folder. No downloading from chat, no extra steps.

Check the numbers before they reach the board

Before the chart goes into your deck, open one of the original board decks and confirm the extracted revenue figures match what's on the slide, and check that the FRED values line up with the quarters you asked for. A quick spot check now beats a correction in the meeting.

6. Ready to try for yourself?

Use Claude to connect internal data with external context — and deliver the full picture.