Loading

Build customer personas

Create personas with demographics, goals, and pain points synthesized from your research data.

15 minMarketingClaude

1. Describe the task

Building customer personas usually means manually reviewing interviews, surveys, and support tickets to find patterns. Claude analyzes all your research data simultaneously—spotting behavioral trends across hundreds of data points that you'd miss reviewing files one by one—then builds personas based on how customers actually use your product.

Tell Claude what you're trying to understand about your customers, then ask for data-driven personas with journey maps showing where people struggle.

I've uploaded customer feedback from different sources—could be sales call notes, support conversations, survey responses, whatever we've collected. Figure out what types of customers we have based on their actual behavior and problems.

Create an interactive artifact where I can explore each persona and see their journey. Show their goals, what frustrates them, and include actual quotes from customers. Make the artifact professionally and elegantly designed, as it will be shared with others. Focus on creating analytical and helpful content. Take time to analyze thoroughly, outline carefully, and validate your work.

2. Give Claude context

To create personas grounded in actual behavior rather than assumptions, provide Claude with data that reflects real customer behavior. This includes customer descriptions of their problems, frequently asked support questions, peak times for seeking assistance, mentioned and unmentioned features, and how they discuss competitor solutions.

Upload your customer research files and connect your CRM and customer experience tools so Claude can analyze patterns across all your data sources to create personas grounded in actual behavior rather than assumptions.

Required context

Upload your customer research files and enable access to your CRM, like HubSpot, and to your customer service data, like Intercom, so Claude can analyze patterns across all your data sources.

Customer interview transcriptsPDF
Survey responsesFILE

3. What Claude creates

Claude analyzes your customer data across Intercom conversations, HubSpot deal notes, interview transcripts, and survey responses and finds behavioral segments that explain the mixed feature adoption. Claude then creates an interactive artifact where you can explore each persona, click through their journey stages, and see the data that defines each behavioral pattern.

I've analyzed your customer feedback and built an interactive persona explorer. Here's what I found:

View your Customer Persona Explorer

The artifact shows 3 distinct customer types based on behavioral patterns in your data. Click between personas to see:

  • Who they are and what they're trying to accomplish
  • Their journey from first contact through daily use
  • Specific pain points at each stage with actual customer quotes
  • Where they get stuck and why

Each journey stage is clickable so you can navigate through the timeline and see the quotes that define each moment. The patterns are based on recurring themes across your feedback—not assumptions about who we think customers are, but what the data actually shows about how different groups use your product and where they struggle.

4. Follow up prompts

Continue the conversation with Claude to refine, expand, or explore further.

Create a written report for distribution

Convert the interactive visualization into a document format for distribution. Claude creates a narrative report that leadership can read asynchronously, with the findings and implications spelled out clearly rather than requiring exploration of the artifact.

Create a written report from your analysis that I can share with our executive team. Include the behavioral segments you found, what each segment needs, journey friction points, and specific recommendations for our product roadmap.

Identify the biggest revenue opportunity

Translate persona insights into concrete product decisions by identifying which segment to focus on and what specific changes would improve their experience and increase value realization.

Which segment represents the biggest revenue opportunity if we optimized the product experience for them? Walk through what we'd need to change.

Find quick wins from support tickets

Identify quick wins that would reduce support volume and improve experience for your biggest customer group, making the research immediately actionable.

For the largest segment, pull the most common support ticket themes and show me which product changes would eliminate the top three issues.

5. Tricks, tips, and troubleshooting

Check the actual files before requesting changes

Claude's in-chat preview shows a simplified version of what it created. The actual file—Word document, spreadsheet, or artifact—contains formatting, features, and design elements that may not show up in the preview. Open the real file to see the complete work before asking Claude to revise anything.

Connect your tools to avoid stale data

Uploading files gives Claude a snapshot of your data at one moment. If you store customer interviews in Google Drive, support tickets in Zendesk, or feedback in Intercom, add those connectors so Claude can pull data directly. Your personas reflect current information without manually exporting and uploading files each time.

Use Projects for ongoing work

Maintain context—uploaded files, previous work, ongoing decisions— across all conversations within that Project through the Project Knowledge and Memory.This can be helpful for work that develops over time. Upload initial customer research to a Project, and when you add new interviews weeks later, Claude still has access to the original data. Your personas evolve with previous context rather than starting fresh each conversation. Projects work like persistent workspaces instead of isolated chats.

6. Ready to try for yourself?

Connect your customer data sources and see what behavioral patterns Claude finds across interactions, helping you to segment customers by how they actually behave rather than assumptions.