Loading

Build financial models

Create investment analyses with complete financial models, scenario planning, and risk evaluation.

20 minFinanceClaude
Loading

1. Describe the task

Investment analysis means pulling data from research platforms, building financial models, and formatting to firm standards—work that can occupy analysts for days. Claude connects to your data sources and generates working models based on your deal parameters. You review the assumptions and edit directly in Excel with formulas intact, rather than building from scratch.

Tell Claude about your investment opportunity and what your partners need to see. Be specific about the deal parameters, key questions, and timeline.

I'm evaluating MediTech Solutions (healthcare SaaS) and need a complete investment analysis.

Deal structure: $75M growth equity stake at 3.6x ARR entry, exit at 7.0x in year 5. Current metrics are $50M ARR growing 35% with 18% EBITDA margin.

Get the company financials from Daloopa - search for MediTech Solutions and pull their historical revenue, EBITDA margins, customer metrics, and growth rates.

Pull healthcare SaaS comparables from S&P Global - find public companies in the sector and get their current trading multiples, growth rates, and margin profiles. I need this to validate our 7.0x exit assumption.

Search the web for healthcare SaaS customer concentration benchmarks - the company mentioned their top 3 customers represent about 40% of revenue and I need to know if that's typical or concerning for this sector. Also look up recent healthcare SaaS growth trends to stress-test the 35% growth assumption.

Retrieve our IC template from Box - search the "IC Templates" folder and use the private equity model format as the structure.

Key questions to address: How do returns look if growth slows to 25% or 20%? What does the customer concentration risk mean for our downside scenario? How does our 7.0x exit assumption compare to where public healthcare SaaS companies are trading today?

Create an Excel model with scenarios (base, upside, downside), sensitivity analysis on growth and exit multiple, risk assessment focusing on customer concentration, and a comps table showing where public companies trade. Use sophisticated private equity formatting with premium visual quality, an intentional color scheme, working formulas, frozen panes, and conditional formatting.

2. Give Claude context

Connect your data platforms so Claude conducts research and analysis based on current data rather than requiring manual gathering from multiple sources.

Required context

Use connectors to give Claude access to financial data providers. Browse through the connector library in your settings to find tools from trusted financial partners.

Enable connections to S&P Global, Daloopa, and Box so Claude can access your financial research stack.

Optional context

Make sure Web Search is enabled so Claude can incorporate current market context and historical scenario precedents.

3. What Claude creates

Claude pulled financials from Daloopa, analyzed healthcare SaaS comparables from S&P Capital IQ, built three-scenario projections with sensitivity analysis, and formatted the multi-sheet model to match your IC template standards.

I've created your investment analysis model.

Data sources used:

  • Pulled MediTech's financial history from Daloopa (verified the $50M ARR, 35% growth rate, 18% EBITDA margin)
  • Retrieved 7 healthcare SaaS comparables from S&P Global (Veeva, Doximity, Health Catalyst, Phreesia, Certify, NextGen, HealthStream)
  • Searched web for healthcare SaaS customer concentration norms - found 40-45% concentration in top 3 customers is common for companies at this scale, though concentration typically decreases as ARR crosses $100M
  • Used the "Growth Equity Model Template v3" from your IC Templates folder in Drive

Model structure:

  • Executive Summary - Deal parameters, three-scenario returns (Bear: 2.2x/17% IRR, Base: 3.0x/25% IRR, Bull: 4.1x/33% IRR), investment thesis, and risk overview
  • Financial Model - 5-year projections with blue-text assumption cells, automatic calculations through P&L and cash flows, exit valuation at 7.0x ($225M EV, $146M cash return on $75M invested)
  • Scenario Analysis - Three scenarios varying growth (25-45% range), margin expansion (18-24% EBITDA), and exit multiples (5.5-8.5x), plus IRR sensitivity table across 25 combinations
  • Risk Assessment - Seven risks mapped: customer concentration (42% in top 3), CMS reimbursement changes, Epic/Cerner competition, platform scalability, key person risk, data security compliance, and market saturation. Each includes likelihood, impact, and mitigation approach
  • Comps & Valuation - Public healthcare SaaS companies trading at 4.5x median ARR multiple vs. MediTech's 3.6x entry. MediTech shows 35% growth vs. peer median of 18% and Rule of 40 score of 53 vs. peer median of 28

Customer concentration finding: The 42% concentration matches sector norms at this revenue scale. Web research shows similar-sized healthcare SaaS companies typically see this decrease to 25-30% as they cross $100M ARR through customer base expansion.

Exit multiple assumption: The 7.0x exit sits above current public comps (4.5x median) but below where faster-growing peers traded 18 months ago (8-10x range). Assumes market multiples recover partially and MediTech's growth premium commands a valuation spread.

All formulas are functional. Color coding follows PE standards (blue inputs, black calculations, green cross-sheet references).

View your financial model

4. Follow up prompts

Continue the conversation with Claude to refine, expand, or explore further.

Create the IC memo

Turn your financial model into a written investment recommendation. Claude converts the numbers and analysis into a narrative memo that explains the returns, risks, and why this deal makes sense.

Take the key insights from this model and create an investment memo. Use our standard IC template from Drive. Structure it with these sections: Deal Overview, Investment Thesis, Returns Summary, Key Risks, Recommendation.

Validate the growth assumptions

Check if your projections match reality. Claude researches how similar companies actually grew at this stage and tells you if your forecast is reasonable or too optimistic.

These growth numbers feel optimistic. Pull actual growth trajectories from similar healthcare SaaS companies—either from our portfolio or public comps. Show me year-over-year growth rates for companies that started at $50M ARR. Does our path match reality or are we being too aggressive?

Research recent exit multiples

Use Research to find current transaction data across multiple sources. Research takes a few minutes but delivers a thorough report with verified citations. With financial data connectors enabled, Claude can cross-reference your internal knowledge with external market data.

Find healthcare SaaS exit transactions in the last 18 months for companies in the $50-100M ARR range. What multiples did they actually achieve? How does our 7.0x exit assumption compare to recent deals, not just public trading multiples?

5. Tricks, tips, and troubleshooting

Keep comps fresh with connected data

Once you connect S&P Capital IQ or Daloopa, refresh comparable company multiples without manual updates. Say: "Pull latest healthcare SaaS comps and update the valuation sheet." Your benchmarking stays current as public market multiples shift.

Work directly in your spreadsheet with Claude

Once Claude creates your financial model, download and open the file in Excel. With Claude for Excel, you can get instant explanations of any formula, test scenarios without breaking dependencies, or trace errors to their source. Claude provides cell-level citations for every calculation. Claude for Excel is available on all paid plans.

Unlock further capabilities

In addition to the ability to connect to financial data tools, Claude for Financial Services adds expanded services. In addition to financial data connections, receive specialized Skills for institutional-grade analysis and frameworks, such as those for financial analysis or valuation. Also receive expert implementation support through tailored onboarding, training, and best practices.

6. Ready to try for yourself?

Connect Claude to your data platforms, point to the deal you're evaluating, and receive working spreadsheets for financial analyses.