Loading

Build interactive diagram tools

From body systems to molecular structures, turn a detailed prompt into a working reference app with the depth and design you specify.

15 minPersonalClaude

1. Describe the task

Claude can build interactive tools that let you engage with material directly, whether that's anatomy, chemistry diagrams, or historical timelines. The precision of your prompt shapes the sophistication of the result.

Describe the experience you want: what you're learning, how you want to interact with it, where the data comes from, and your aesthetic standards. Think of your prompt as a design brief.

You don't need to start this specific. Begin with the experience you want, then fold in technical constraints like the SVG fill and UBERON notes as you discover what trips the build up.

Build an interactive anatomy explorer using @ebi-gene-expression-group/anatomogram from npm. Use homo_sapiens.male.svg and homo_sapiens.brain.svg. Don't generate diagrams yourself—these SVGs contain accurate illustrations with UBERON ontology IDs already embedded. Embed the SVGs directly into the HTML—no fetch requests needed.

Critical: The SVGs style all elements with fill:none;stroke:none by default, making them invisible. After loading, apply default fills and strokes before any other styling. Also set cleanupIds: false when optimizing (the UBERON IDs are how you target elements) and remove the visibility:hidden attribute in JavaScript.

Design requirements: Restrained and sophisticated. No glows, no emojis, no neon. Warm colors over cold. Serif headings, sans-serif body, monospace for data. Think premium medical reference, not generic AI output.

Add tabbed information panels, physical-feeling sound feedback, and content rich enough to actually learn from. Build to flagship quality from the start—I'll iterate until this is exceptional.

2. Give Claude context

The prompt above supplies its own context: the data source (the anatomogram package with its UBERON IDs), the interaction model (hover, click, tabbed body systems), and the design standard (premium medical reference, warm colors, serif headings). Claude builds from exactly what you pin down, so each of those choices shows up in the result.

Required context

Artifacts are standalone, interactive outputs that Claude creates in a dedicated window alongside your conversation. When you ask for an interactive tool like this anatomy explorer, Claude typically builds it as an artifact automatically, rendered and ready to use.

Optional context

For complex multi-component apps, raise the effort level in the model menu, or turn on thinking if your model has that toggle, so Claude can plan architecture before building.

3. What Claude creates

Claude builds a fully functional React application with the visual design, interaction patterns, and educational content you specified, ready to use immediately in the artifact viewer.

Done! I've built your anatomy explorer with the medical-grade SVGs, proper UBERON targeting, and the restrained design system you described.

What's included:

1. Dual-view explorer

Toggle between full-body and brain views. The full-body view organizes systems by color (skeletal, muscular, nervous, circulatory, respiratory, digestive) with proper anatomical positioning.

2. Interactive elements

Hover any structure to see its name, UBERON ID, and primary function. Click for deeper information: clinical relevance, related structures, and quick facts. I've populated approximately 40 structures with learning-grade content.

3. System filters

Tabs let you isolate individual body systems. When you select "Skeletal," non-skeletal structures fade while relevant bones gain emphasis and become interactive.

4. Sound design

Subtle audio feedback on hover and selection. Soft clicks and tones that feel physical, not digital. Muted by default; toggle in the corner.

5. Design details

Warm beige background, terracotta and slate accents, no harsh colors. Playfair Display for headings, Inter for body text, IBM Plex Mono for data. Generous whitespace, no visual clutter.

4. Follow up prompts

Continue the conversation with Claude to refine, expand, or explore further.

Add self-testing

Layer in more functionality, like an active learning mode that reinforces retention.

Add a quiz mode where I'm shown a description or function and have to identify the correct structure. Track my accuracy and show which systems I struggle with.

Add advanced features

Ask Claude to expand anatomical detail where you want more granularity.

Add more body systems to the diagram. Also make the brain view more detailed.

Generate companion materials from the same session

Continue learning from different mediums. The app and study materials can share a source of truth.

From the anatomical data in this explorer, generate a printable PDF study guide with the same structures organized by system, plus a set of Anki-compatible flashcards I can import. Keep the terminology and clinical correlations consistent with what's in the app.

5. Tricks, tips, and troubleshooting

Paste errors directly into chat

When something breaks, like a structure that won't highlight or a system tab that stops filtering, paste the error message or describe what you're seeing. Claude can trace the logic and identify the issue so you don't need to debug the code yourself.

Long sessions compound rather than drift

Claude maintains your design decisions and technical context across extended conversations. Your tenth iteration still remembers your original aesthetic requirements, technical constraints, and every refinement in between. You can plan for sustained building sessions rather than trying to specify everything upfront.

Include known troubleshooting upfront

If you've hit quirks before—from previous Claude sessions or your own debugging—mention them in the prompt. This example notes that the anatomogram SVGs render invisible by default and that UBERON IDs get stripped during optimization. Without those notes, Claude writes working code that produces a blank screen, then spends iterations diagnosing.

Spot-check the panels before you study from them

The anatomogram package supplies the accurate illustrations, but Claude writes the text in the information panels: each structure's function, clinical relevance, and quick facts. Before relying on the explorer as a study tool, click through a few structures and compare what the panels say against your textbook or lecture notes. Flag anything that doesn't match and ask Claude to correct it.

Add sources to make it yours

Claude's context window handles substantial material. If you have a textbook chapter, lecture notes, or syllabus you want the app to cover, paste the whole thing rather than summarizing. Claude extracts structure and prioritizes content more effectively from complete sources than from your condensed version.

6. Ready to try for yourself?

Pick something you've been meaning to understand. Claude builds the tool; you do the learning.