Loading

Call prep

Where the deal is and what to ask on this call.

10 minSalesClaude Cowork
Loading

Set up

Try a plugin

The Sales plugin ships with /call-prep and other deal-cycle skills as a starting point, already structured to read the opp, the transcripts, and the plan and write a sheet you can scan a minute before the call. If your admin manages plugins and it's not available yet, skip this step. The prompt below works without it.

SalesProspect, craft outreach, and build deal strategy faster. Prep for calls, manage your pipeline, and write personalized messaging that moves deals forward.
Add
/call-prepPrepare for a sales call with account context, attendee research, and suggested agenda.
Open in Claude
/account-researchResearch a company or person and get actionable sales intel.
Open in Claude

Connect your tools

Claude is more powerful when it works directly with your systems. You control permissions and access. Learn about tool access.

Add a connector for each tool you want Claude to use.

Salesforce
Connect
ApolloOptional
Surface recent intent signals and contact changes so the prep sheet is current.
Connect
Google Drive
Connect

Set your working folder

Drag the files you'll use (the mutual action plan, your own notes, the proposal) into one folder on your machine, then point Claude at it. Claude reads from it and writes the prep sheet back to it. If you prep calls regularly, create a project from that folder so your account context, instructions, and memory stay attached.

Accounts / Northwind / calls
mutual-action-plan.xlsxApr 14, 202622 KB
call-notes-apr10.docxApr 10, 202611 KB
proposal-v2.pdfApr 8, 2026410 KB
In Cowork’s chat bar:Accounts / Northwind / calls

The prompt

Copy this into Claude

I'm meeting Northwind tomorrow. From the Salesforce record, the last three Gong transcripts, and the mutual action plan, write the prep sheet: where the deal is, what they care about, the two or three asks I should make on this call, and the likely objections with our response.

Accounts / Northwind / calls

Why this works

Prompt

Ask for what to do on the call. "Two or three asks I should make" turns the sheet from a recap into a plan, so you walk in knowing what you need to land before the call ends.

Prompt

Pair objections with responses. "With our response" means each likely pushback comes with the line you'll use, drawn from what's already worked on the transcripts.

Source

Give enough history to spot patterns. Naming the last three Gong calls gives Claude enough history to spot what the buyer keeps returning to, which is where "what they care about" comes from.

Source

Include the documents you maintain. The mutual action plan and your own notes sit in the working folder, so deal status is read from the document you actually maintain, not just the CRM stage field.

Get a better draft

Practice

Add an example to match. Drop an example you like into the folder and Claude matches your structure and voice.

Practice

Ask it to flag uncertainty. Add "flag anything you're not confident about" so you know where to look first when you review the draft.

Make Claude work for you

A plugin skill is a starting point. Customize it with your own practices and expertise, or save what you've done as a skill of your own. A few minutes of conversation and it runs with your standards from then on.

Make what we've done in this task so far into a skill, or edit the /call-prep skill with my feedback.

Accounts

Make it repeatable

Run it before every external call

Prep should be waiting before the meeting reminder fires. Ask Claude to set up a scheduled task, or open Scheduled in the sidebar, and the customized skill builds a sheet for every external call on your calendar each morning.

Set up a scheduled task for every weekday at 7:30am: run /call-prep for each external meeting on today's calendar and write each sheet to the matching account's calls folder under Accounts.

Accounts
Scheduled taskActive
Morning call prep

Runs /call-prep for each external meeting on today's calendar and writes the sheet to the account's calls folder.

Every weekday at 7:30 AMOpen in Claude

Share with your teammates

Your customized /call-prep now carries your discovery framework, your objection playbook, and your sheet format. Share it so every rep walks into calls with the same prep, and managers can read any sheet the same way.

Going forward