Loading

Build a campaign brief

A formatted campaign brief from rough notes.

10 minMarketingClaude Cowork
Loading

Set up

Try a plugin

The Marketing plugin ships with /campaign-plan as a starting point, already structured around objective, audience, message, and metrics. If your admin manages plugins and it's not available yet, skip this step. The prompt below works without it.

MarketingCreate content, plan campaigns, and analyze performance across marketing channels. Maintain brand voice consistency, track competitors, and report on what’s working.
Add
/campaign-planGenerate a full campaign brief with objectives, audience, messaging, channel strategy, content calendar, and success metrics.
Open in Claude
/draft-contentDraft blog posts, social media, email newsletters, landing pages, press releases, and case studies with channel-specific formatting and SEO recommendations.
Open in Claude

Connect your tools

Claude is more powerful when it works directly with your systems. You control permissions and access. Learn about tool access.

Add a connector for each tool you want Claude to use.

Set your working folder

Drag the files you'll use (the strategy notes, your brief template, the brand guidelines) into one folder on your machine, then give Claude access to it in the Claude desktop app. Claude reads from it and writes the formatted brief and deck back to it. If you'll spin up campaigns regularly, create a project from the parent Campaigns folder so the template and brand voice stay attached.

Campaigns / Spring-Launch
strategy-notes.docxApr 24, 202622 KB
brand-guidelines-2026.pdfJan 8, 20262.1 MB
brief-template.docxFeb 3, 202618 KB
In Cowork’s chat bar:Campaigns / Spring-Launch

The prompt

Copy this into Claude

Turn the strategy notes into a formatted campaign brief: objective, audience, key message, channel plan, timeline, and success metrics. Then build a short deck from the brief to walk the team through at kickoff. Keep the voice consistent with our brand guidelines.

Campaigns / Spring-Launch

Why this works

Prompt

Name the sections. Listing objective, audience, message, channels, timeline, and metrics up front means the brief follows your template, not a generic outline reviewers have to remap.

Prompt

Ask for both deliverables at once. "Build a short deck from the brief" gets you the kickoff artifact in the same pass, so the brief and the slides tell exactly the same story.

Source

Point to your style guide. "Consistent with our brand guidelines" points at the file in the folder, so headlines and copy come back sounding like you, not like a template.

Source

Let the working folder supply context. Strategy notes, template, and brand guide sit in the working folder, so the brief and deck are written back next to the source and the campaign folder is complete from day one.

Get a better draft

Practice

Add an example to match. Drop an example you like into the folder and Claude matches your structure and voice.

Practice

Ask for options. Add "draft three versions with different angles" and pick the one that works best, or mix the best lines.

Make Claude work for you

Tell Claude your own rules for this task, such as your brand voice and your metrics framework, then save what you've done as a skill of your own. A few minutes of conversation and it runs with your standards from then on.

Make what we've done in this task so far into a skill called /campaign-brief.

Campaigns

Review the skill, and save it if Claude hasn't already.

Make it repeatable

Run it on every new campaign

Strategy notes get dropped, the brief should already be drafting. Ask Claude to set up a scheduled task, or open Scheduled in the sidebar, and /campaign-brief runs every weekday morning against any new strategy-notes files in Campaigns.

Set up a scheduled task for weekdays at 9 am: check Campaigns for new strategy-notes files and run /campaign-brief on each one, writing the brief and kickoff deck to a subfolder named for the campaign.

Campaigns
Scheduled taskActive
Campaign brief from strategy notes

Checks Campaigns each weekday morning for new strategy-notes files, runs /campaign-brief on each, and writes the brief and deck to a campaign subfolder.

Every weekday at 9 am — Campaigns folderOpen in Claude

To use a folder on your computer during a scheduled task, keep your computer on and awake with the Claude desktop app open so Claude can access it.

Share with your teammates

Your /campaign-brief skill now carries your template, your brand voice, and your metrics framework. Share it so every campaign owner starts from the same structure, and stakeholders see one consistent brief format no matter who runs the program.

Going forward