Loading

Chart your data in conversation with Claude before you commit to a reading

Upload a CSV and Claude builds the correlation grid inline, flagging the patterns worth a second look. The flags are a starting point — you click into what's interesting and the conversation goes from there.

15 minEducationClaude
Loading

1. Describe the task

You have data and want to see what's in it before you start working. Ask Claude, and the chart comes back with a read on what stands out — from there you work through it together.

Here a researcher has survey data on study habits and GPA before a committee meeting. Claude builds a clickable matrix, opens scatters on demand, and flags two findings worth a closer look.

Show me what this data is telling me. I'm looking for the strongest relationships in here. Can you give me a correlation matrix and let me click into any pair to see the scatter? Flag anything that surprises you. Don't hold back on making this readable; I'm presenting this to a committee.

2. Give Claude context

The CSV is the context. Two lines in the prompt shape what comes back: "flag anything that surprises you" asks Claude to bring a read alongside the chart, and naming the audience ("for a committee") shapes how much the labels assume.

Required context

Upload the CSV.

Survey responsesCSV

3. What Claude creates

Claude builds the grid, then calls out what stands out. The clickable matrix shows every pair; below it Claude flags which cells cut against the expected story. The flags are worth checking — a striking cell can be real, or a confound, or a quirk of this sample, and the chart makes all three look the same. The follow-ups below are how you figure out which.

Claude's response with a clickable correlation matrix for the survey data: summary cards for students, average GPA, sleep, and attendance, a five-by-five grid of correlation cells with a legend, and two flagged findings — attendance outpredicts study hours on GPA, and screen time barely touches GPA directly

4. Follow up prompts

Continue the conversation with Claude to refine, expand, or explore further.

Click into the visual to go deeper on one piece

Click any cell in the matrix and Claude opens a scatter for that pair below — the grid stays, the detail expands beneath. You can ask Claude to split that scatter by a third variable to see if the relationship holds.

Split the attendance-GPA relationship by study hours. For students in the top quartile of study time, does attendance still predict GPA?

Ask Claude to write up what the chart showed

Claude writes the report paragraph based on what the chart showed — including where to hedge — and you edit from there.

Write the paragraph about attendance and GPA for my report, based on what the chart shows. Flag where I should hedge.

Ask Claude to turn the chart into a quiz

Claude picks cells from the matrix, you say what you'd conclude, and it catches overclaims before the committee does.

Quiz me on the matrix. Show me a few cells and ask what I'd conclude — catch me if I read causation into a confound.

5. Tricks, tips, and troubleshooting

How you word your prompt shapes what you get

Adding "flag anything that surprises you" gets interpretation alongside the chart — which cells deserve attention, which cut against the expected story. Without that line, you get the matrix and do the reading yourself. Works on any data you're about to write about: results before a report, exported analytics before a status doc.

Check the visual against your own understanding

The pattern Claude flagged is a starting point. A striking cell can be real, or a confound, or a quirk of the sample — the chart makes all three look the same. The follow-ups are where you figure out which, and you're the one deciding what holds up.

What to do with the visual next

Hover for options: copy as image for slides, or Save as Artifact if you want something interactive to share with collaborators. Or ask Claude to write the report paragraph from what the chart showed — that's the piece you bring to the committee.

6. Ready to try for yourself?

Try it on the dataset you've been meaning to look at — upload the CSV, ask what's in it, and let the first chart show you where to dig. Web or desktop at claude.ai.