Loading

Clean up promotional emails

Claude in Chrome can scan your inbox, identify promotional and marketing emails, and flag them for your review. You decide what to delete in bulk rather than clicking through one by one.

15 minClaude in Chrome
Clean up promotional emails result

1. Describe the task

Promotional emails accumulate faster than you can unsubscribe. Claude in Chrome can scan through your inbox, identify marketing emails, newsletters, and automated notifications, then present them as a list for you to review before deleting in bulk.

Tell Claude what to look for and what to leave alone. It flags candidates for deletion and is instructed to wait for your approval before deleting them.

Find emails I likely don't need so I can review and bulk delete.

Flag these:

  • Promotional emails from retailers/brands
  • Newsletters I haven't opened in 3+ months
  • Automated notifications (delivered shipping updates, expired calendar reminders)
  • Marketing emails from SaaS products

Don't flag:

  • Emails from actual people (not automated)
  • Anything with attachments
  • Anything from [my company domain]

Output: Show me the list organized by sender so I can review before deleting.

2. Give Claude context

Claude works within your Gmail session. It can read email content, see sender information, and check whether you've opened messages.

Required context

Before starting your Claude in Chrome session, make sure you're logged into your Gmail account.

3. What Claude creates

Claude uses your session to scan and sort through your inbox. Claude presents what it found, organized for your review.

I've scanned your inbox and found 847 emails that match your criteria. Here's the breakdown by sender:

Retailers and brands (312 emails)

  • Amazon promotional: 89 emails
  • Target Circle: 45 emails
  • Nordstrom: 38 emails
  • Best Buy deals: 31 emails
  • Various other retailers: 109 emails

Unopened newsletters (203 emails)

  • Morning Brew: 67 emails (last opened 4 months ago)
  • The Hustle: 52 emails (never opened)
  • Various Substack newsletters: 84 emails

Automated notifications (198 emails)

  • Amazon shipping updates: 76 emails (all delivered)
  • Google Calendar reminders: 44 emails (past events)
  • LinkedIn notifications: 78 emails

SaaS marketing (134 emails)

  • Notion tips: 23 emails
  • Figma updates: 19 emails
  • Various trial follow-ups: 92 emails

I left alone:

  • All emails from people (not automated senders)
  • 34 emails with attachments
  • Everything from your company domain

Ready to delete all 847, or would you like to keep any of these senders?

4. Follow up prompts

Continue the conversation with Claude to refine, expand, or explore further.

Adjust and proceed

Keep certain senders or categories, then confirm the deletion.

Keep Morning Brew and the Figma updates. Delete everything else.

Unsubscribe from unwanted messages

For senders that keep filling your inbox, have Claude unsubscribe instead of just deleting.

For the retailers with more than 15 emails, go through and unsubscribe me instead of just deleting. I don't want to continue receiving these messages.

Flag subscription emails you may have missed

While scanning emails, Claude can spot receipts and payment confirmations from services you might have forgotten about.

While you're in there, can you find any recurring payment emails? I want to see which subscriptions I'm paying for and see if there are some I forgot to cancel.

5. Tricks, tips, and troubleshooting

Permissions before taking actions

Whether Claude asks for approval before clicking "send," "publish," "post," "submit," or similar action buttons depends on your request and your permission mode. These actions include sending emails, posting to social media, submitting forms, or messaging others on your behalf. To review them first, say so in your prompt and consider switching to Manually approve (Ask before acting in the classic side panel).

Save and schedule your cleanup

Once your cleanup prompt works well, ask Claude to save it as a skill. Next time, just type "/" to select it instead of rewriting the whole prompt. If you still have the classic side panel, click the shortcut icon below the prompt to save it as a shortcut.

To run it on a schedule, open Claude Desktop and set up a scheduled task with the same prompt, plus a line asking Claude to use Claude in Chrome. Set the task to require your computer. It works only while your computer is awake, with Claude Desktop and Chrome open.

Claude keeps working in the background

Claude keeps scanning even when you switch to other tabs—as long as Chrome is open. Turn on notifications in extension settings to get alerted when Claude finishes or needs your approval. You'll see a desktop notification when the cleanup list is ready.

6. Ready to try for yourself?

Claude in Chrome is available to all paid plan users. Install the extension, sign in with your Claude account, and try this workflow on your inbox today. Pin the extension to your toolbar for quick access.