Loading

Clickable prototype from real components

A clickable HTML prototype built from your real library.

15 minDesignClaude Cowork
Loading

Set up

Try a plugin

The Design plugin ships with /design-handoff already structured to read a flow description and a component library and emit a wired, clickable HTML build. If your admin manages plugins and it's not available yet, skip this step. The prompt below works without it.

DesignAccelerate design workflows — critique, design system management, UX writing, accessibility audits, research synthesis, and dev handoff. From exploration to pixel-perfect specs.
Add
/design-handoffGenerate developer handoff specs from a design.
Open in Cowork
/ux-copyWrite or review UX copy — microcopy, error messages, empty states, CTAs.
Open in Cowork

Connect your tools

Claude Cowork is more powerful when it works directly with your systems. You control permissions and access. Learn about tool access.

Navigate to Customize → Connectors in Cowork to set up.

Figma
Read the published components and variables so the prototype uses the real library.
Connect
GitHub
Pull the design-system package so generated markup matches what engineering ships.
Connect
Google DriveOptional
Read the flow description and write the prototype link back to the project doc.
Connect

Set your working folder

Drag the files you'll use (the flow description or spec, the component library export, your tokens, sample content) into one folder on your machine, then point Cowork at it. Cowork reads from it and writes the prototype HTML back into a subfolder. If you prototype regularly, create a Cowork project from that folder so your library and conventions stay attached.

Prototypes / Invite-Flow
invite-flow-spec.docxApr 26, 202631 KB
tokens.jsonApr 20, 202618 KB
design-system.cssApr 20, 2026142 KB
In Cowork’s chat bar:Prototypes / Invite-Flow

The prompt

Copy this into Claude Cowork

Build a clickable HTML prototype of the flow in this folder using only components from our design system library. Wire up the navigation, use realistic placeholder data, and write it to prototype/index.html so I can click through in a browser.

Prototypes / Invite-Flow

Why this works

Prompt

Limit it to your own materials. No invented UI; everything maps to the real library.

Prompt

Describe what each interaction should do. Clicking actually moves; users test a flow, not pictures.

Prompt

Ask for realistic sample content. No lorem ipsum; the screens read like the product.

Source

Give it the source files directly. Tokens and CSS ship into the prototype unchanged.

Get a better draft

Practice

Add an example to match. Drop an example you like into the folder and Cowork matches your structure and voice.

Practice

Ask it to flag uncertainty. Add "flag anything you're not confident about" so you know where to look first when you review the draft.

Make Cowork work for you

The plugin's /design-handoff is a generic starting point. Once Step 2 produces a build you'd actually put in front of a participant, tell Cowork to write your version of the skill. Layer in your component naming, your data fixtures, your interaction conventions, and the wrapper page your prototypes always sit in. A few minutes of conversation and the skill runs with your standards from then on.

Make what we've done in this task so far into a skill, or edit the /design-handoff skill with my feedback.

Prototypes

Make it repeatable

Share it as an artifact

A prototype you have to email around gets stale. Ask Cowork to publish it as an artifact and every reviewer and test participant has one link — re-run the skill (or schedule it) to refresh.

Publish that prototype as an artifact. Add a small "v2, v3" version stamp in the corner.

Prototypes / Invite-Flow

Rebuild it on every spec change

The spec moves, the prototype should follow without a request. Type /schedule in the prompt, or open Scheduled in the Cowork sidebar, and set the customized skill to rebuild each morning from whatever is in the folder.

/schedule Weekdays at 7am, check Prototypes/Invite-Flow for changes and re-run /design-handoff, rebuilding prototype/index.html and bumping the version stamp.

Prototypes
Scheduled taskActive
Daily prototype rebuild

Each weekday at 7am, checks the project folder for spec or library changes, re-runs /design-handoff, and rebuilds the clickable HTML with a bumped version stamp.

Every weekday at 7 am · checks Prototypes/Invite-Flow for changesOpen in Cowork

Share with your teammates

Your customized /design-handoff now carries your component map, your data fixtures, and your wrapper page. Share it so any designer on the team can go from spec to clickable build the same way, and concept testing stops waiting on someone who knows how to wire frames by hand.

What changes for early concept testing