Loading

Compare products across sites

Claude in Chrome reads the specs from multiple product pages you have open, normalizes the data, and creates a comparison table in a Google Doc. You stop tab-switching and start deciding.

15 minPersonalClaude in Chrome
Compare products across sites result

1. Describe the task

You've got four browser tabs open with different laptops—or TVs, or vacuums, or whatever you're comparing. Each site shows specs differently: one says "RAM," another says "Memory," a third buries it in a collapsible section. You're switching back and forth, trying to remember which one had better battery life. Claude in Chrome can read each product page, pull the specs, normalize the labels, and build a comparison table in Google Docs.

Open the product pages you want to compare. Tell Claude which specs matter to you, and it handles the rest.

I'm trying to decide between a few laptops and I have the product pages open in different tabs. Can you look at each one, pull out the specs, and put them in a Google Doc so I can compare them side by side?

I care most about: processor, RAM, storage, screen size, battery life, and weight. Let me know which one wins on each category.

2. Give Claude context

Claude reads directly from the product pages you have open—switching between tabs to extract the specs, then creating a comparison table with everything normalized into consistent columns.

Required context

Tell Claude which products you're wanting to compare or open the product pages in separate browser tabs. Log into Google Docs so Claude can draft the comparison there. Claude navigates between tabs on its own—you just need everything accessible in your browser.

If you're comparing several products, consider telling Claude which specs matter most upfront. Otherwise it will pull everything it finds, which can make the table wider than you need.

3. What Claude creates

Claude analyzes and extracts information from across tabs, drafting a comparison doc that highlights which product wins each category, and gives a quick recommendation.

4 Laptops Compared

Comparison doc created

I found these products across your open tabs:

  • Dell XPS 15 (dell.com) — $1,499
  • MacBook Pro 14" (apple.com) — $1,999
  • Lenovo ThinkPad X1 Carbon (lenovo.com) — $1,649
  • HP Spectre x360 (hp.com) — $1,399

Spec Comparison

Here's the comparison based on the specs you care about:

Price
- Dell XPS 15: $1,499
- MacBook Pro 14": $1,999
- ThinkPad X1: $1,649
- HP Spectre: $1,399
- Winner: HP Spectre

Processor
- Dell XPS 15: Intel i7-13700H
- MacBook Pro 14": Apple M3 Pro
- ThinkPad X1: Intel i7-1365U
- HP Spectre: Intel i7-1360P
- Winner: MacBook (M3 Pro)

RAM
- Dell XPS 15: 16 GB
- MacBook Pro 14": 18 GB
- ThinkPad X1: 16 GB
- HP Spectre: 16 GB
- Winner: MacBook (18 GB)

Storage
- Dell XPS 15: 512 GB SSD
- MacBook Pro 14": 512 GB SSD
- ThinkPad X1: 512 GB SSD
- HP Spectre: 1 TB SSD
- Winner: HP Spectre (1 TB)

Screen
- Dell XPS 15: 15.6" OLED
- MacBook Pro 14": 14.2" Liquid Retina
- ThinkPad X1: 14" IPS
- HP Spectre: 13.5" OLED
- Winner: Dell (15.6" OLED)

Battery
- Dell XPS 15: 13 hours
- MacBook Pro 14": 17 hours
- ThinkPad X1: 15 hours
- HP Spectre: 12 hours
- Winner: MacBook (17 hrs)

Weight
- Dell XPS 15: 4.2 lbs
- MacBook Pro 14": 3.4 lbs
- ThinkPad X1: 2.48 lbs
- HP Spectre: 3.01 lbs
- Winner: ThinkPad (2.48 lbs)

Quick Notes

  • Lenovo listed battery as "up to 15 hours" and HP said "12 hrs mixed use"—I normalized both to comparable estimates
  • Dell's page said "Memory" instead of RAM; HP buried it in the "Tech Specs" accordion
  • The Intel laptops have upgradeable RAM (user-accessible slots); the MacBook's 18GB is soldered and fixed
  • The ThinkPad keyboard is consistently rated best-in-class if you type a lot—worth considering beyond just specs

I've created the comparison in a Google Doc with the winner in each row highlighted.

Bottom Line

The MacBook wins the most categories (processor, RAM, battery) but costs $350–600 more than the others.

  • If portability is your priority: The ThinkPad is the clear choice—it's nearly 1 lb lighter and $350 less than the MacBook.
  • If you want the best performance and battery regardless of price: The MacBook is hard to beat.

I can also pull real-world battery tests from reviews if you want—manufacturer claims are often optimistic.

4. Follow up prompts

Continue the conversation with Claude to refine, expand, or explore further.

Add another option

Expand your comparison as you find more candidates. Claude adds new products to the existing doc without starting over.

I just found one more laptop option. Can you add it to the doc and update the comparison?

Check reviews for the top pick

Before deciding, see what actual buyers say. Claude can scan reviews and summarize common praise and complaints.

The MacBook looks like the best specs, but what are people saying about it? Can you check reviews and tell me if there are any common complaints I should know about?

Find the best price

Once you've picked a winner, Claude can check multiple retailers to find the lowest current price.

I think I want the MacBook Pro. Can you check a few sites and find where it's cheapest right now?

5. Tricks, tips, and troubleshooting

Drag tabs into Claude's tab group

If you already have relevant product page tabs open, you can drag them into Claude's designated tab group. You'll see a banner highlighting the group of tabs that Claude is active in. Claude can read and work across all tabs in the group simultaneously—no tab-switching required. Whether Claude asks for permission before visiting new sites depends on your permission mode. You can grant site-level permissions for websites you trust, allowing Claude to work without repeated approvals on those specific domains.

Save your comparison template as a skill

If you research products regularly, ask Claude to save your workflow as a skill. Next time you're comparing options, just type "/" and select it for Claude to follow the same directions. If you still have the classic side panel, click the shortcut icon below a previous prompt to save it as a shortcut instead.

6. Ready to try for yourself?

Claude in Chrome is available to all paid plan subscribers. Install the extension, describe or open a few product pages you're comparing, and ask Claude to build your comparison.