Loading

Competitive teardown and positioning gaps

Where you win, where you're exposed, what they shipped.

10 minProductClaude Cowork
Loading

Set up

Try a plugin

The Product Management plugin ships with /competitive-brief and other market-analysis skills as a starting point, already structured to build a matrix and score gaps. If your admin manages plugins and it's not available yet, skip this step. The prompt below works without it.

Product ManagementWrite feature specs, plan roadmaps, and synthesize user research faster. Keep stakeholders updated and stay ahead of the competitive landscape.
Add
/competitive-briefCreate a competitive analysis brief for one or more competitors or a feature area.
Open in Claude
/roadmap-updateUpdate, create, or reprioritize your product roadmap.
Open in Claude

Connect your tools

Claude is more powerful when it works directly with your systems. You control permissions and access. Learn about tool access.

Add a connector for each tool you want Claude to use.

Set your working folder

Drag the files you'll use (your product overview doc, last quarter's positioning one-pager, any competitor screenshots or pricing PDFs you've already collected) into one folder on your machine, then point Claude at it. Claude reads from it and writes the matrix and gap brief back to it. If you refresh this every quarter, create a project from that folder so your competitor list, instructions, and memory stay attached.

Product / competitive / q2
our-product-overview.docxApr 4, 202696 KB
positioning-one-pager-q1.pdfJan 12, 2026412 KB
acme-pricing-apr.pngOptionalApr 18, 2026388 KB
northwind-onboarding-01.pngOptionalApr 18, 2026356 KB
In Cowork’s chat bar:Product / competitive / q2

The prompt

Copy this into Claude

Build a competitive teardown of Acme and Northwind against us. Browse their product, docs, changelog, pricing page, and recent reviews, and produce a feature and positioning matrix. Call out where we clearly win, where we're exposed, and everything they shipped last quarter that we haven't answered.

Product / competitive / q2

Why this works

Prompt

Name the competitors, not the category. Two or three named products keeps the research targeted and the matrix readable; "the market" turns into a survey nobody finishes.

Source

List the sources to browse. "Product, docs, changelog, pricing page, and recent reviews" sets the research scope so the teardown covers what they ship, what they charge, and what customers actually say.

Source

Use internal sources, not your website. "Our docs and Figma" means your column in the matrix reflects what you've actually built and designed, not what marketing says on the website.

Prompt

Ask what still needs a response. "Everything they shipped last quarter that we haven't answered" turns the changelog into a backlog conversation, separate from the evergreen positioning.

Get a better draft

Practice

Add an example to match. Drop an example you like into the folder and Claude matches your structure and voice.

Practice

Ask it to flag uncertainty. Add "flag anything you're not confident about" so you know where to look first when you review the draft.

Make Claude work for you

A plugin skill is a starting point. Customize it with your own practices and expertise, or save what you've done as a skill of your own. A few minutes of conversation and it runs with your standards from then on.

Make what we've done in this task so far into a skill, or edit the /competitive-brief skill with my feedback.

Product / competitive

Make it repeatable

Refresh it every quarter

Competitors keep shipping after you've looked. Ask Claude to set up a scheduled task, or open Scheduled in the sidebar, and the customized skill re-browses the competitor set and rewrites the matrix on a weekly check.

Set up a scheduled task for every Monday at 9am: if a new quarter folder exists under Product/competitive, run /competitive-brief, write the matrix and gap brief there, and post a one-line summary of new exposed cells.

Product / competitive
Scheduled taskActive
Quarterly competitive teardown

Runs /competitive-brief against the standing competitor set and writes the refreshed matrix and unanswered-ships list to the quarter's folder.

Every Monday at 9:00amOpen in Claude

Share with your teammates

Your customized /competitive-brief now carries your competitor set, your matrix taxonomy, and your scoring language. Share it so PMs, marketers, and sellers all read the market against the same grid, and the "where are we exposed" conversation starts from one source of truth.

Going forward