Loading

Build the competitive comparison doc

Claude reads competitor materials against your positioning, writes the win/lose/draw, and outputs a sales deck and Excel matrix.

10 minMarketingClaude Cowork
Loading

Set up

Try a plugin

The Marketing plugin ships with /competitive-brief as a starting point, already structured to read a competitor's public materials against your positioning and write the comparison brief. If your admin manages plugins and it's not available yet, skip this step. The prompt below works without it.

MarketingSkills to draft content, plan campaigns, hold brand voice, and report on performance
Add
/competitive-briefRead competitor materials against your positioning and write the comparison brief
Open in Claude
/campaign-planDraft the campaign brief from a goal
Open in Claude

Connect your tools

Claude is more powerful when it works directly with your systems. You control permissions and access. Learn about tool access.

Add a connector for each tool you want Claude to use.

Google Drive
Your positioning doc, messaging framework, and the last comparison deck so the new one matches.
Connect
Slack
The #competitive channel where the question came in — and where the answer goes back.
Connect
HubSpotOptional
Win/loss notes and deal context so the comparison reflects what actually closes.
Connect

Set your working folder

Drag the files you'll use (the competitor's pricing page PDF, their datasheet, your positioning doc, last quarter's comparison deck) into one folder on your machine, then give Claude access to it in the Claude desktop app. Claude reads from it and writes the deck and the Excel matrix back to it. If you track this competitor every quarter, create a project from that folder so the sources and instructions stay attached.

Competitive / Acme
acme-pricing-page.pdfApr 28, 2026312 KB
acme-datasheet.pdfApr 28, 20261.1 MB
positioning-v7.docxApr 12, 202688 KB
comparison-Q1.pptxJan 30, 20262.3 MB
In Cowork’s chat bar:Competitive / Acme

The prompt

Copy this into Claude

Here's the competitor's site, pricing page, and recent announcements, plus our positioning doc. Build a structured comparison: where we win, where they win, and where it's a draw. Output a PowerPoint deck for sales and an Excel workbook with the feature-by-feature matrix.

Competitive / Acme

Why this works

Prompt

Ask for a verdict, not a list. "Where we win, where they win, where it's a draw" forces a position on every row instead of a neutral feature dump.

Prompt

Name both output formats. The deck is what sales presents. The Excel matrix is what they filter when a prospect asks about one specific feature.

Source

Anchor to your positioning. Including your own positioning doc means the "where we win" rows use your language, not the competitor's framing.

Source

Use their public materials. Pricing pages and datasheets are what prospects see — comparing against those keeps the deck defensible in front of a customer.

Get a better draft

Practice

Add the audience. Say "for an enterprise security buyer" or "for a mid-market ops lead" and the win/lose framing shifts to what that buyer cares about.

Practice

Add your last deck as the template. Drop last quarter's comparison into the folder and Claude matches the slide structure and tone.

Make Claude work for you

Tell Claude your own rules for this task, such as your deck template and your matrix columns, then save what you've done as a skill of your own. A few minutes of conversation and it runs with your standards from then on.

Make what we've done in this task so far into a skill called /competitor-comparison.

Competitive / Acme

Review the skill, and save it if Claude hasn't already.

Make it repeatable

Run it on a schedule

Competitors ship and reprice without telling you. Ask Claude to set up a scheduled task, or open Scheduled in the sidebar, and /competitor-comparison re-reads their public pages, refreshes the matrix, and flags what changed since last time.

Set up a scheduled task for the 1st of each month: run /competitor-comparison against the competitor's public pages and the sources in this folder, refresh the Excel matrix, and draft a summary of what changed for me to post to #competitive.

Competitive / Acme
Scheduled taskActive
Monthly competitor refresh

Runs /competitor-comparison against the competitor's public pages and the sources in this folder, refreshes the Excel matrix, and drafts a summary of what changed for you to post to #competitive.

Every 1st of the monthOpen in Claude

To use a folder on your computer during a scheduled task, keep your computer on and awake with the Claude desktop app open so Claude can access it.

Share with your teammates

Your /competitor-comparison skill now carries your positioning, your deck template, and your matrix columns. Share it so PMM, sales enablement, and the field answer the same competitor question the same way.

Going forward