Loading

Contract redlining

Clause-by-clause G/Y/R with redlines you can send back.

15 minLegalClaude Cowork
Loading

Set up

Try a plugin

The Commercial Legal plugin ships with /review and other commercial-contracting skills as a starting point, already structured to walk an agreement against your playbook, flag the deviations, and draft the redlines. It's one of twelve practice-area plugins for legal teams. If your admin manages plugins and it's not available yet, skip this step. The prompt below works without it.

Commercial LegalReviews vendor agreements, NDAs, and SaaS subscriptions against your sales-side or purchasing-side playbook, tracks renewals and cancel-by deadlines before they’re missed, routes escalations to the right approver, and translates reviews into summaries business stakeholders will actually read.
Add
/reviewReview a vendor agreement, NDA, or SaaS subscription against your playbook.
Open in Claude
/escalation-flaggerRoute a contract issue to the right approver per the escalation matrix in your practice profile, and draft the ask.
Open in Claude
/cold-start-interviewRun the cold-start interview to learn your commercial contracts practice and write your team practice profile.
Open in Claude

Connect your tools

Claude is more powerful when it works directly with your systems. You control permissions and access. Learn about tool access.

Add a connector for each tool you want Claude to use.

Ironclad
Pull the counterparty draft and your playbook from the Ironclad workflow; the clause table and redline write to your working folder.
Connect
Microsoft 365
Draft redlines as tracked changes in the Word file and save to SharePoint.
Connect
iManage
Read the incoming draft, prior redlines, and your precedent library from the matter workspace.
Connect
NetDocuments
Read the incoming draft and your playbook from the matter workspace; the clause table writes to your working folder.
Connect

Set the working folder

Put the incoming MSA and your contract playbook in one folder on your machine, then in the Claude desktop app click + Add folder and select it. Save it as a project so your playbook, instructions, and memory stay attached and you don't re-upload them for the next contract — Claude reads from the folder and writes the clause table and redlined draft back to it.

Contracts / Acme-MSA
Acme-MSA-v3-counterparty.docxApr 24, 2026182 KB
contract-playbook-2026.pdfJan 6, 2026412 KB
In Cowork’s chat bar:Contracts / Acme-MSA

The prompt

Copy this into Claude

Review this MSA clause by clause against our contract playbook. For each clause, mark it green, yellow, or red against our standard, explain why in one or two sentences, and where it's yellow or red draft the redline and the rationale for opposing counsel.

Contracts / Acme-MSA

Why this works

Prompt

Compare against your own baseline. G/Y/R means deviation from your playbook, not a textbook.

Prompt

Ask for the fix and the reasoning. Paste-ready language plus rationale that holds up with counsel.

Prompt

Save the detail for the problems. One line for standard clauses; detail goes where the risk is.

Source

Write results back to the same folder. Review and redline write back next to the original.

Get a better draft

Practice

Add an example to match. Drop an example you like into the folder and Claude matches your structure and voice.

Practice

Ask it to flag uncertainty. Add "flag anything you're not confident about" so you know where to look first when you review the draft.

Make Claude work for you

A plugin skill is a starting point. Customize it with your own practices and expertise, or save what you've done as a skill of your own. A few minutes of conversation and it runs with your standards from then on.

Make what we've done in this task so far into a skill, or edit the /review skill with my feedback.

Contracts

Make it repeatable

Share it as an artifact

A review memo is stale the moment opposing counsel sends v4. Ask Claude to publish the clause table as an artifact and the deal team has one link — re-run the skill or schedule it to refresh.

Publish that clause table as an artifact for the deal team. Re-run it against whatever the latest counterparty draft is in this folder, and keep a short "what changed since last turn" note at the top.

Contracts / Acme-MSA

Run it on every new contract

Paper arrives, the first-pass review should already be waiting. Ask Claude to set up a scheduled task, or open Scheduled in the sidebar, and set the customized skill to run every weekday morning, checking the intake folder for new contracts.

Set up a scheduled task for weekdays at 9am: check Contracts/Intake for new files and run /review on each one, writing the clause table and redlined draft to a subfolder named for the counterparty.

Contracts
Scheduled taskActive
First-pass contract review

Each weekday at 9am, checks Contracts/Intake for new files, runs /review on each one, and writes the clause table and redlined draft to a counterparty subfolder.

Every weekday at 9 am — checks Contracts/Intake for new filesOpen in Claude

Share with your teammates

Your customized /review now carries your playbook, your red-flag list, and your fallback positions. Share it so every reviewer on the team scores paper the same way, and the business sees a consistent first pass no matter who picks it up.

What changes for the contracts queue