Loading

Contract to ledger extraction

ASC 606 fields pulled from the contract, exceptions flagged before they hit the GL.

10 minFinanceClaude Cowork
Loading

Set up

Try a plugin

The Finance plugin ships with /journal-entry and seven other close-week skills as a starting point, already structured to read source documents and produce a structured accounting record. If your admin manages plugins and it's not available yet, skip this step. The prompt below works without it.

FinanceStreamline finance and accounting workflows, from journal entries and reconciliation to financial statements and variance analysis. Speed up audit prep, month-end close, and keeping your books clean.
Add
/journal-entryPrepare journal entries with proper debits, credits, and supporting documentation for month-end close.
Open in Claude
/close-managementManage the month-end close process with task sequencing, dependencies, and status tracking.
Open in Claude

Connect your tools

Claude is more powerful when it works directly with your systems. You control permissions and access. Learn about tool access.

Add a connector for each tool you want Claude to use.

Ironclad
Read executed contracts straight from the CLM, including amendments and order forms.
Connect
NetSuite
Populate the rev-rec schedule and check what's already been booked for the customer.
Connect
SalesforceOptional
Cross-check deal terms against what the opportunity record says was sold.
Connect

Set your working folder

Drag the files you'll use (the executed PDFs, your rev-rec intake template, your accounting policy memo) into one folder and point Claude at it. Claude reads each contract and writes the populated intake sheet and the exception list back to it. Create a project from your rev-rec folder so the policy, the field list, and the standard-deal patterns stay attached.

Revenue / Intake / 2026-W17
Northwind-MSA-executed.pdfApr 24, 20261.1 MB
Helio-order-form-3.pdfApr 25, 2026340 KB
revrec-intake-template.xlsxJan 6, 202622 KB
asc606-policy.mdNov 4, 202518 KB
In Cowork’s chat bar:Revenue / Intake / 2026-W17

The prompt

Copy this into Claude

Extract the ASC 606 fields (performance obligations, standalone selling price, contract term, billing schedule, variable consideration) from every executed contract into the rev-rec intake sheet, and flag any that don't match a standard pattern for my review before booking.

Revenue / Intake / 2026-W17

Why this works

Prompt

List the exact fields you need. Listing the exact ASC 606 inputs means the intake sheet comes back with the columns your policy uses, not generic contract metadata.

Prompt

Ask it to flag the exceptions. Asking for exceptions keeps the accounting judgment with you; standard deals flow, the weird ones stop at your desk.

Prompt

Process the whole batch at once. Claude works the whole batch in one pass, so the intake sheet covers the week, not one PDF at a time.

Source

Put your definitions in the folder. "Standard pattern" means whatever your asc606-policy memo says it means.

Get a better draft

Practice

Ask for the clause reference. Add "cite the section number for each extracted field" so the audit trail is one click from the value.

Practice

Add a filled example sheet. Drop a filled example in the folder and Claude matches your column order, naming, and dropdown values exactly.

Make Claude work for you

A plugin skill is a starting point. Customize it with your own practices and expertise, or save what you've done as a skill of your own. A few minutes of conversation and it runs with your standards from then on.

Make what we've done in this task so far into a skill, or edit the /journal-entry skill with my feedback.

Revenue / Intake

Make it repeatable

Run it when contracts close

Signed contracts come in all week. Ask Claude to set up a scheduled task, or open Scheduled in the sidebar, and the customized skill watches the executed-contracts folder and processes new arrivals into intake.

Set up a scheduled task for every weekday at 5pm: run the contract-to-ledger skill on any executed contract added to Revenue/Intake since the last run, append to the intake sheet, and post the exception list to #revenue-ops.

Revenue / Intake
Scheduled taskActive
Contract intake to rev-rec

Daily at 5pm, extracts ASC 606 fields from any new executed contracts, appends to the intake sheet, and posts exceptions to #revenue-ops.

Every Weekdays at 5:00pmOpen in Claude

Share with your teammates

Your customized skill now carries your field list, your policy memo, and your definition of a standard deal. Share it so every revenue accountant runs the same extraction and the exception queue is one list, not five inboxes.

What changes for revenue accounting