Loading

Create a company newsletter

Stay informed with a publication-style digest that synthesizes company news from all your channels.

10 minClaude

1. Describe the task

Claude can read across your company channels, identify what matters to you, and package it into a publication-style digest. You get curated company intelligence delivered in a format you'll actually want to read.

Tell Claude which week to summarize and point to the channels or topics that matter most. Ask for an interactive publication with data visualizations showing data and trends.

Create a weekly digest for Oct 14-20 for my company.

Pull information from relevant channels in my Slack, such as #company-announcements, #product-updates, #leadership, and any other channels where major decisions happened.

Include data visualizations where useful. Use a dense but readable layout. Pack information efficiently and use sophisticated typography and spacing.

Go for a British newspaper aesthetic: no gradients, shadows, rounded corners, or bright colors. Print-like typography with tight leading. Include institutional publishing elements—standfirsts, pull quotes with left borders, desk attributions, sourced charts using Chart.js. This should look hand-crafted by an editorial designer. Include substantive developments formatted like a real publication I'd read on Sunday evening.

2. Give Claude context

To create your digest, Claude needs access to your workspaces. Claude can read across all your channels to identify which updates are important to include.

For a more complete view, add additional sources where company information that you want to include lives.

Required context

In Settings > Connectors, find and enable your Slack connector and Google Drive and Gmail integrations.

Google Drive documents, coupled with Gmail and Slack discussions, offer both informal and formal information for complete coverage.

3. What Claude creates

Claude reads across all your channels, filters for important discussions, and organizes updates into topic-based sections. You'll receive a clear summary of events, without needing to piece together information from various messages.

Here's your digest for October 14-20:

View your Interactive HTML artifact

The publication includes:

  • Lead story at top with three-tier headline structure and key metrics
  • Section navigation (Briefing, Product, Customers, Company, Outlook)
  • Feature request trends chart comparing Q3 to Q4 (interactive Chart.js bar chart)
  • Customer feedback volume over time (line chart showing requests, positive feedback, issues)
  • Article summaries with desk attribution and read times
  • Metric cards showing revenue closed, pipeline status, key numbers
  • Deal activity cards organized by outcome (closed, pipeline, lost)

You can share the artifact link, convert to PDF for printing, or ask me to post a condensed version to Slack.

4. Follow up prompts

Continue the conversation with Claude to refine, expand, or explore further.

Expand coverage and depth

Add more pages and mimic a full publication. Tell Claude to include more channels in its search and create corresponding sections for each.

Turn this artifact into a complete online publication with clickable sections and full articles. Give each department its own section with more in-depth analysis, charts, pull quotes, and context.

Add visualizations

Include charts, tables, or other visual elements to make new data and trends immediately visible.

Add Chart.js visualizations: customer sentiment (positive vs issues, 4-week trend), engineering velocity (features shipped per week), pipeline breakdown by stage with values. Use line charts for trends, bar charts for comparisons.

5. Tricks, tips, and troubleshooting

Use prompting techniques to trigger specific designs

The prompt includes phrases like "Print-like typography" or "Institutional publishing elements". These descriptions help inspire Claude to design and format your information in a way that mimics digital publications and online news sites. Without them, Claude may default to more basic formatting.

Share the artifact

After Claude creates an artifact, share it with a link. People you invite need a Claude account. If someone requests changes, you can ask Claude to update the artifact.

Tune preferences over time and create skills

As you discover how you like your content formatted and which channels for sourcing information work best, give Claude feedback and ask to create a Skill. Learn more about how to create a custom skill using Claude.

6. Ready to try for yourself?

Connect your company tools and get a readable digest, so you spend minutes on curated reading instead of hours catching up across channels and platforms.