Loading

Create a custom webpage

Build a portfolio site to showcase your work and learn how to deploy it live without writing a line of code.

15 minPersonalClaude

1. Describe the task

Claude's vision and coding abilities work together to transform your descriptions and images into working web interfaces. Paired with your resume and past projects, Claude can create a portfolio that reflects both your professional narrative and preferred design style.

Tell Claude to build your portfolio site using your uploaded resume and project files. Specify your design preferences and that you need guidance on how to eventually deploy it.

Help me create a professional portfolio HTML page to showcase my professional career and accomplishments. I've uploaded my resume, project descriptions, and some design inspiration files. Use those to understand my background and aesthetic preferences.

For the design direction, I want something sophisticated and editorial—think high-end creative agency, not corporate template. Avoid generic layouts, AI-looking gradients, or too much symmetry. The sites I admire (in the uploads) have an organic, hand-crafted quality with unexpected details.

After you create it, walk me through publishing it live on the internet. Assume I've never deployed a website—I need exact steps that don't require any coding knowledge.

2. Give Claude context

Provide Claude with information on your professional background and design preferences to create a site that authentically represents your work.

Required context

Upload files that capture your professional story, like your resume, past projects, and other achievements you want to highlight.

Also include any files that convey your aesthetic preferences. Screenshots of portfolios you admire or even UI code snippets from designs you like help Claude understand your aesthetic direction.

ResumePDF
Project descriptions (3-5 detailed examples of your best work)PDF
Design inspiration (screenshots of portfolios you admire)PNG

3. What Claude creates

Claude builds a complete portfolio page as an HTML artifact. The artifact includes your professional information, project showcases, and design choices to match your aesthetic preferences.

I've created your portfolio site. The design pulls from the editorial, hand-crafted aesthetic in your inspiration files—I avoided symmetrical layouts and corporate templates in favor of something that feels more organic. The tape effects you mentioned appear on project cards, and I added subtle scroll animations that activate as you move through the page.

Your resume information structures the About section, while your project descriptions each get their own showcase area with space for images and details. The typography uses a serif-sans pairing that matches the sophisticated tone you wanted, and the color palette comes from analyzing your design references. View your portfolio webpage

You can open this in any browser to see how it looks. If you want to adjust colors, change project order, or modify any of the text, let me know what you'd like different.

4. Follow up prompts

Continue the conversation with Claude to refine, expand, or explore further.

Deploy your site live

Claude can connect to Netlify to take your artifact's code and deploy it as a live website—no coding required on your end. Claude can also explain how to update the site later.

Using the code from my portfolio artifact, I want to create a real site. Use my Netlify connector to create a new site project and deploy this as a live website. Give me the URL once it's live, and explain how I can update the site later if I want to make changes.

Build interactive effects

Add polish through coded animations and interactions. Claude can write HTML, CSS, and JavaScript to add functional behavior to your site—hover effects, scroll animations, or interactive elements that respond to user actions.

Add hover effects on the project cards—maybe a subtle shift or border change. When I scroll to a section, have the heading fade in slightly. Nothing flashy, just refined interactions that show attention to detail.

Expand one project into a detailed case study

Deep-dive into your most important work with the full design process.

Take the Infrastructure Monitoring Dashboard project and expand it into a full case study page. Include the problem, research phase, design process, iterations, challenges we faced, how we solved them, and measurable impact. Add sections for wireframes, user feedback, and lessons learned.

5. Tricks, tips, and troubleshooting

Improve the design of your outputs

Claude can sometimes opt for more functional design choices—standard fonts, default colors, adequate spacing. For more varied outputs, try using different prompting techniques. Reference quality benchmarks ("top-tier consulting report," "premium SaaS product"), frame Claude as a domain expert ("approach this as a senior designer would"), or ask Claude to grade and refine its own output against high quality standards. You can also tell Claude what not to do ("avoid generic corporate blue," "don't use default typography"). Getting to your final result can take iteration—after the first output, assess what's missing and prompt for improvements.

Use Skills for consistent design standards

Create a Skill that packages your visual references, successful examples, and specific design preferences so Claude can apply your established standards without re-explaining your preferences every time. Ask Claude to help create a content design skill to bundle your formatting preferences, aesthetic direction, and quality standards into a reusable workflow. Learn more about creating Skills.

6. Ready to try for yourself?

Work with Claude to build a portfolio page that represents your work and learn to deploy it live—all without writing code.