Loading

Create a process flowchart

Turn written procedures into visual flowcharts that make complex processes easier to follow and share.

15 minClaude

1. Describe the task

Work with Claude to transform dense process documentation into flowing visual diagrams that show how your system actually works. Through conversation, you'll map out decision points, alternative paths, and volume distributions—turning dense documents into clear visualizations your team can use in real-time.

I'm uploading our enterprise software implementation playbook—42 pages of customer onboarding procedures that nobody can navigate in real-time. We have a few different paths based on data quality, integration capability, resources, and deployment readiness.

Can you help me visualize this so we can see the whole system in one view and understand how customer volume distributes across the different paths.

Create a Sankey flow diagram with organic curved paths. Make it screenshot-worthy with professional, bold typography and a natural color palette. Enable interactive zoom and pan with smooth Bezier curves. Apply Tufte-level information design.

2. Give Claude context

Provide your process document so Claude can identify the structure, decision points, and flow logic that make up your procedure to map it out visually.

Required context

Upload a file of your procedure document. Click the (+) button in the chat bar to browse through your files, or alternatively, drag and drop files into the chat box area.

Procedure documentPDF

3. What Claude creates

Claude analyzes your process documentation and transforms it into an interactive Sankey flow diagram that visualizes implementation pathways and volume distribution across paths. Each implementation phase becomes a clickable card that reveals the detailed documentation behind it.

Done! I've created a flowchart of your customer onboarding process. Let me show you what I've mapped out.

Here's what the visualization shows:

The Flow Structure

I've used flowing bands where the width shows you volume—so you can immediately see that most customers (62%) take the primary path, while smaller percentages take the alternatives:

  • Primary Path (sage green, 62%) — Widest band, most common route
  • Alternative Path (terracotta, 23%) — Medium band for data prep
  • Enhanced Path (plum, 12%) — Narrower band for premium service
  • Exit Path (red, 3%) — Thin band showing where customers drop off

Interactive Phase Cards

Click any phase card to see detailed documentation including:

  • Full process overview and qualification criteria
  • Key activities and deliverables
  • Common issues and success factors
  • Timeline and resource requirements

Next steps: Review the flow with your team and let me know if any decision points need adjustment or if there are edge cases I should add.

View your implementation flow visualization

4. Follow up prompts

Continue the conversation with Claude to refine, expand, or explore further.

Export to other formats and platforms

Using connectors like Mermaid Chart, Claude converts artifact diagrams to editable formats, generates shareable links, and provides portable code for cross-platform embedding and team collaboration

Can you convert this artifact flowchart to Mermaid.js format using the Mermaid Chart connector? I'd like an editable playground link to share with my team and the raw Mermaid code so we can embed it in our docs or export to other platforms.

Add detail to specific sections

Claude can expand on specific parts of the diagram while keeping other sections at their current level of detail, providing deeper understanding where you need it.

The implementation phase has a lot more steps than shown. Can you expand that section to include: technical discovery call, sandbox setup, data mapping session, initial configuration, testing phase, and training? Keep the other sections at their current level of detail.

Adjust the visual style

Claude can reorganize flow direction and apply color coding systems to separate different owners or stages in your diagram.

Can you reorganize this to flow left-to-right instead of top-to-bottom? Also use colors to distinguish different team owners—sales in blue, customer success in green, implementation in orange.

5. Tricks, tips, and troubleshooting

Extract structure from messy documentation

Your process document doesn't need perfect formatting. Claude identifies decision points, parallel workflows, and conditional logic from narrative descriptions, bullet lists, scattered emails, or step-by-step instructions. Upload what exists and Claude can map the underlying process structure. You can continue to work with Claude to revise and refine the process as needed.

Make edits as the process evolves

Set up a dedicated Project for process mapping. Then, upload your process documents and flowchart standards to Project Knowledge. When procedures change, start a new conversation in that Project and describe the updates—Claude maintains context on existing diagrams and your conventions, so it updates specific sections while preserving consistency. This transforms flowcharts from static snapshots into living documentation that evolves with your organization, rather than starting from scratch each time something changes.

6. Ready to try for yourself?

Upload any procedure document and see how quickly text-based processes become clear visual workflows your whole team can follow.