Loading

Create a sales proposal presentation

Create a polished client proposal deck with professional layouts data visualizations and cohesive design—then refine through feedback until it matches your standards.

15 minSalesClaude
Create a sales proposal presentation result

1. Describe the task

Claude can build complete presentation decks with thoughtful slide layouts, clean data visualizations, and consistent typography. Describe your proposal content and design preferences, and Claude creates a professional deck. Treat that first version as a draft rather than the finished deliverable, and plan to revise it a few times.

The conversation can continue as long as the work requires, so you can reference earlier decisions, reuse approaches that worked, and maintain consistency across rounds of feedback without starting over or re-explaining context.

I'm putting together a proposal deck for Midwest Regional Health, a healthcare network we've been in conversations with about our patient engagement platform.

Search my Google Drive for documents with "Midwest Regional" in the title—there should be discovery call notes, their RFP, and a competitive analysis we did. Also pull our standard pricing sheet.

Pull the relevant information to build out these slides: Make sure to include executive summary, their challenges, our solution and how it addresses their specific situation, implementation approach, pricing, case study (find a similar healthcare client we can reference), timeline and next steps. Keep the deck to about seven slides.

Design direction: Clean and professional, but not sterile. I want something modern and approachable while still appropriate for hospital executives. Use premium typography (not default fonts) and our brand colors from the logo I'm uploading. Make sure text is conservatively sized so nothing gets cut off, and verify that no elements overlap.

2. Give Claude context

Connect Claude to your files and provide brand assets so the proposal pulls from your actual client materials and reflects your visual identity.

Required context

Enable the Google Drive integration so Claude can search for and pull from your discovery notes, RFPs, competitive analysis, and past proposals. Upload your company logo for color extraction and brand consistency. If you have a past deck with the look you want, share it as a style reference—showing works better than describing.

Past proposal slidesPPTX
Discovery call notesDOC
Company logoJPEG

Optional context

For more complex, multi-step tasks raise the effort level in the model menu, or turn on thinking if your model has that toggle, for Claude to consider sophisticated layouts and narrative structure throughout the slides.

3. What Claude creates

Claude searches your connected files, synthesizes the relevant information, and delivers a complete proposal deck with professional layouts and consistent design, ready for refinement based on your feedback.

I found several relevant documents in your Drive: the Midwest Regional discovery call notes from October, their RFP response, your competitive analysis, and your standard pricing sheet. I've synthesized these into a proposal deck.

Sales Proposal – Midwest Regional Health (7 slides)

The design uses your brand's navy blue as the primary color with a warm teal accent. I've kept text conservatively sized throughout for projector readability and verified that no elements overlap.

Here's how I structured the content from your documents:

  • Executive summary pulls from your RFP response's recommendation section
  • Challenges slide uses the three pain points from your discovery notes: fragmented patient communication, 23% no-show rate, and staff burnout from manual outreach
  • Case study features Northern Health Partners (34% improvement in appointment adherence)—the closest match to their situation from your past work

Let me know what's working and what you'd like adjusted.

4. Follow up prompts

Continue the conversation with Claude to refine, expand, or explore further.

Tighten the slide your client reads first

Pricing is where hospital executives slow down, so give that slide its own pass.

The pricing slide is too dense. Split the implementation fee and the annual subscription into separate line items, and move the support details into a smaller note at the bottom. Keep the layout consistent with the rest of the deck.

Reframe the story around their goals

Their RFP already names what they care about, so borrow its language.

Rewrite the executive summary to lead with the three challenges from the discovery notes, then show how we address each one. Use the same terms their RFP uses for their goals, and keep it to four bullet points.

5. Tricks, tips, and troubleshooting

Reference earlier decisions as you iterate

The conversation holds context across many rounds of feedback. You can say "use the same layout approach as the challenges slide" or "go back to the color we used before" without re-explaining. This keeps iterations faster and more consistent.

Higher effort helps when synthesizing multiple sources

When Claude needs to pull from discovery notes, RFPs, and past proposals to build a cohesive narrative, a higher effort level gives it time to plan how the pieces fit together. The model also reasons through visual hierarchy and slide structure more carefully, so you spend less time fixing layouts and formatting. For decks with data visualizations or complex information, the difference in polish is noticeable.

Check the numbers before you present

Claude pulls figures from several documents at once, so a pricing line or a case study stat can come from an older version of a file. Before the deck goes to the client, verify the pricing slide and any quoted results, like the 34% improvement in appointment adherence, against the source documents in your Drive.

6. Ready to try for yourself?

Connect your Drive, point Claude to your client materials, and describe the deck you need. Claude synthesizes the content and handles the design while you shape it through feedback until it's suited to your standards and ready to present.