Loading

Create brand assets

Generate professional business cards, flyers, and marketing materials that match your exact branding guidelines—ready to print or edit.

15 minMarketingClaude
Create brand assets result

1. Describe the task

Claude's ability to read images, process design references and write code allows it to quickly generate visual materials that capture your preferred style across formats. Claude can turn ideas, handwritten sketches, or brand documents into custom assets and QR codes—ready to edit or print.

Tell Claude what materials you need and upload your branding guidelines so Claude can match your visual identity.

I need two things for my coffee shop, Morning Ritual:

  1. Business card (3.5" × 2") with:
  • My contact info: 125 Hudson Street, New York, NY 10013, morningritualnyc.com
  • QR code to my website (make this with rounded corners instead of blocky squares—more organic and unique)
  • Print specs: 32pt cardstock, soft-touch coating, with bleeds and crop marks
  1. Matching flyer (18" × 24") that I can:
  • Edit in the future if needed
  • Print professionally for our storefront

Match my branding guidelines document I've uploaded. Follow the typography, colors, and spacing exactly. The design should feel dawn-inspired with soft watercolor circles, paper grain, and organic dispersion with a premium, hand-crafted feel. Make sure no elements overlap or run off the page. Evaluate and grade your work to make sure all these standards are met. If there is room for improvement in your designs, iterate until you've reached success.

2. Give Claude context

Your brand guidelines document tells Claude the specific details to maintain visual consistency. This can include your typography choices (fonts, sizes, weights), color palette (hex codes and when to use each color), spacing rules (margins, padding, hierarchy), and aesthetic direction (mood, style, design principles).

Required context

Upload your brand or style guidelines so Claude can match your exact visual identity—typography, colors, spacing, and overall aesthetic. In this case, the style guide is uploaded as a PDF.

Style guidePDF

3. What Claude creates

Claude generates files that match your branding guidelines—ready to send to the printer or edit yourself.

I'll create your Morning Ritual materials following your branding guidelines.

Your deliverables:

  1. Business Card PDF – morning_ritual_business_card.pdf Print-ready 3.5" × 2" with 1/8" bleeds, crop marks, watercolor-style dispersed background circles (inspired by painterly aesthetics), paper grain texture, layered typography with letterpress-style depth, and an elegant QR code with rounded corners. Specs included for 32pt cardstock with soft-touch coating.

  2. QR Code – morning_ritual_qr.png High-resolution QR code with rounded corners for organic, elegant appearance. Link to your website.

  3. Promotional Flyer PDF – morning_ritual_poster.pdf Print-ready 18" × 24" with watercolor-inspired dispersed circles, paper grain texture, layered typography with depth, brand values, and complete contact details. CMYK color, 300 DPI, ready for professional printing.

All materials feature painterly watercolor aesthetics with soft dispersed circles, paper grain texture for tactile feel, and layered typography that creates letterpress-style depth. Warm browns (#5F4738, #8B7355), cream backgrounds (#F9F7F3), terracotta and beige accents. No overlapping elements, proper spacing throughout, print-ready specifications included.

4. Follow up prompts

Continue the conversation with Claude to refine, expand, or explore further.

Create a brand document for future work

After your design collaboration, instruct Claude to create a reference document from the insights shared throughout the chat. This transforms your conversation into reusable knowledge you can provide as reference when working with Claude in the future.

Based on our conversation and the materials you just created, write a comprehensive brand guidelines document that captures: color palette with exact hex codes and usage rules, typography specifications (fonts, sizes, weights, spacing), the watercolor and letterpress aesthetic principles, paper grain texture approach, and how to maintain this handcrafted quality. Save this so future conversations can reference it instead of the original files.

Extend your brand to digital

Ask Claude to digitize your existing print materials and develop new digital content to develop an online presence.

Create an HTML page that matches the aesthetic of these print materials—same watercolor circles, paper grain texture effect, layered typography. Include: hero section with the logo, menu with prices, location and hours, and the same elegant feel as the cards. Then walk me through how to deploy it on Netlify or GitHub Pages.

5. Tricks, tips, and troubleshooting

Prevent layout issues upfront

Include audit instructions in your initial prompt: "Make sure no elements overlap, nothing extends past the bleed area, all text stays within safe margins, and the QR code has clear space around it." This prompts Claude to review its work thoroughly on the first attempt, reducing the need for revisions.

Use reference files to bypass lengthy prompts

Upload brand styling documents and screenshots of designs you want to match rather than describing them in words. Tell Claude "match this visual approach" and it quickly interprets the aesthetic—typography style, color relationships, spacing rhythm, overall mood. Visual examples capture subtle qualities that are difficult to articulate in text.

Create a Skill for consistent quality

After refining these materials to your satisfaction, turn the workflow into a reusable Skill. Have a conversation with Claude about creating a skill that captures your specific branding approach, then upload your style guidelines and reference documents to it. Future design requests automatically apply this expertise without re-explaining.

6. Ready to try for yourself?

Bring your ideas to Claude and create brand materials you can edit or send to production.