Loading

Create custom course materials

Transform handwritten equations and notes into formatted LaTeX documents without manual typesetting.

10 minEducationClaude
Create custom course materials result

1. Describe the task

Claude can process visual content and translate mathematical notation into proper LaTeX syntax, which allows you to focus on refining pedagogy rather than wrestling with typesetting commands and box formatting.

Describe the kind of course materials you want Claude to create using your handwritten notes and course objectives.

I'm a math professor converting my handwritten integration notes into professional course materials. I have:

  • Handwritten notes with equations
  • A typed outline of topics

Craft a professional-looking LaTeX document, resembling a published textbook page with colored boxes and precise equations, then convert it to PDF.

2. Give Claude context

To begin, provide context needed to create your course content.

Required context

Upload photos of handwritten notes or equations or any relevant existing course materials.

Click the (+) button in the chat bar to browse and upload your files, or alternatively, drag and drop files into the chat box area.

Handwritten notesJPEG
Class syllabusPDF

3. What Claude creates

Claude generates a complete LaTeX document ready to print as a PDF with professional formatting, colored boxes, formulas and typography ready for students.

I've created your professional calculus textbook chapter on Integration Techniques with the visual design you requested.

Documents Created:

  1. LaTeX Source Code
    View calculus-integration-chapter.tex Complete LaTeX document with all the packages configured for colored boxes, professional fonts, and mathematical notation. You can edit this directly or use it as a template for additional chapters.
  2. Compiled PDF
    View calculus-integration-chapter.pdf 6-page professional textbook showing the final formatted result with all visual elements rendered.

The document compiles cleanly and matches the visual quality of published calculus textbooks. All your whiteboard content has been converted to proper LaTeX with the colored boxes and professional design you wanted.

View your PDF

4. Follow up prompts

Continue the conversation with Claude to refine, expand, or explore further.

Enhance visual design

Add additional design elements beyond the basics—margin notes, visual hierarchies, call-out boxes. Claude applies design thinking to make content more functional and engaging.

Add margin notes with key insights, a visual table of contents at the chapter start, and use different shading for 'Quick Check' boxes where students can test understanding before moving forward.

Generate matching problem sets

Create practice materials that complement educational content. Claude generates exercises organized by difficulty with appropriate scaffolding or solution frameworks.

Create a separate homework assignment document with 15 integration by parts problems organized by difficulty. Include worked solution templates showing the u and dv selection, but leave the actual integration steps blank for students to complete.

5. Tricks, tips, and troubleshooting

Explicitly specify certain visual elements

For a polished, publisher-quality look, tell Claude to use the tcolorbox package for colored theorem and example boxes, instead of standard LaTeX rectangles. The package gives you control over colors, borders, rounded corners, and spacing that makes materials look professionally typeset.

Activate design excellence through framing

Use specific prompting techniques to avoid default outputs. Instead of "create a LaTeX document," say "design this like a premium calculus textbook from a major publisher" or "match the visual sophistication of Stewart's Calculus."

Use projects for consistency across chapters

If you're converting multiple chapters, create a Project that maintains context across conversations. Claude remembers your visual preferences, theorem numbering scheme, color choices, and formatting standards.

6. Ready to try for yourself?

Use Claude to make your handwritten notes and whiteboard lectures accessible to every student with professional, textbook-quality materials.