Loading

Create digital recipe cards

Turn handwritten family recipes into digitally formatted recipes to save and share.

15 minPersonalClaude

1. Describe the task

Claude can analyze and understand images—photos, screenshots, diagrams, handwritten notes—through vision capabilities. Upload your recipe content and Claude extracts text, adds helpful context about ingredients or techniques, and creates digital recipe cards to use and share.

Ask Claude to create a clean, typed version of the recipe, or request a formatted card that preserves the recipe's vintage character while making it readable.

Read this recipe and turn it into something I can share with family. Decode the handwriting, convert vague measurements into precise amounts, and write clear steps.

Create an interactive recipe artifact (for digital sharing). Include:

  • A serving size adjuster that dynamically scales ingredient amounts
  • A small, elegantly integrated "Explore the Tradition" box with buttons that fetch cultural facts when clicked
  • The original handwritten recipe displayed at the end in a museum-quality frame.

2. Give Claude context

Provide the recipe so Claude can read the handwriting, interpret abbreviations, and understand the recipe structure even from faded or damaged recipes.

Required context

Upload a photo or file of your recipe card.
Click the (+) button in the chat bar to browse through your files, or alternatively, drag and drop files into the chat box area. Claude supports various upload formats.

Recipe imageJPEG

3. What Claude creates

Claude delivers a recipe artifact, complete with an interactive serving size adjuster, clear instructions, and cooking insights that honor the original while making it practical for cooking and sharing.

Perfect! I've created your family recipe in two complete formats:

What you're getting:

  1. Interactive HTML artifact — Share this link with family or view on any device. Includes:
  • Complete recipe with scaled ingredient measurements
  • Serving size adjuster that automatically recalculates quantities
  • "Explore the Tradition" section with cultural context about the dish
  • Your original handwritten recipe displayed at the bottom in a museum-quality presentation

The artifact preserves the recipe's character while making it fully usable for modern cooking.

4. Follow up prompts

Continue the conversation with Claude to refine, expand, or explore further.

Request culinary deep-dives

Turn any recipe into a cooking lesson. Claude can explain the reasoning and science behind cooking steps, turning instructions into learning opportunities that help you understand what's actually happening in the pan.

Give me a more detailed walkthrough of the entire recipe. Explain the technique behind the sofrito base—why does the order of adding vegetables matter? What's happening chemically when I brown the rice first?

Quickly create shopping lists

Add to-do or shopping items directly to an existing list in your Reminders app using Claude for iOS. Claude can pull out specific pieces from longer content and reorganize them for a different purpose, like turning a recipe into a shopping list that saves directly to your phone.

I'm making this recipe this week. Create a shopping list with all the ingredients I need, organized by store section, and add the items to my grocery list in my Reminders app. Then, add a reminder to go to the grocery store after work.

Create a complete recipe collection

Build a family cookbook from multiple recipes, with matching structure, tone, and detail level. Claude can take documents in different formats and make them look like they belong together—applying the same design, layout, and structure across everything.

I'm uploading five more family recipes. Format them to match this first one exactly—same layout, typography, color palette—so they feel like a cohesive collection. Create a table of contents page too.

5. Tricks, tips, and troubleshooting

Learn more about the recipe

Missing ingredients or steps? Enable Web Search and specify to Claude that you want to search online: "The ingredient list is water-damaged. Search the web for traditional recipes and intelligently fill gaps based on what's visible and authentic preparation methods." If you have the new Claude experience, there's no web search toggle. Claude searches the web when it helps.

For a more thorough deep dive, enable Research from the (+) menu in the chat bar. It pulls from all relevant connected tools and the web, delivering comprehensive answers with citations. Most reports finish in 5 to 15 minutes, and a complex investigation can take up to 45, with Claude working in the background as it searches. In this case, use Research when you want to learn more about the full context around a recipe. Claude can pull from culinary databases, historical sources, and your own saved recipes across connected tools, then synthesizes everything into a cited report.

Elevate visual quality to your preference

Claude can opt for generic outputs by default. For more unique designs, guide it toward your quality bar. For example, you can try referencing the standard you're aiming for ("make this look like work from a top design agency"), framing the task through expert perspective ("approach this as an experienced designer would"), or asking Claude to grade its output against quality criteria. Getting to your preferred design can take iteration—when something feels basic, pinpoint what's missing and ask for targeted improvements.

Process batches of recipes with consistent formatting

When you need Claude to format multiple items the same way, you can upload them together and specify "use the same template, typography, and color scheme across all of these." Claude will apply consistent formatting. This works for recipe cards, product sheets, team profiles, or any collection where visual consistency matters.

Vary the format to suit your purpose

Claude can create the same content in multiple formats depending on how you'll use it. Request an HTML artifact for digital sharing, then share it and send the link to others. Whether and how you can share it depends on your Claude plan. Request a PDF when you need something to print or download.

6. Ready to try for yourself?

Work with Claude to transform handwritten family recipes into beautifully formatted versions to share, print, frame, or use for cooking.