Loading

Create health and exercise notes

Research specific exercises and save organized notes directly to your Notes app.

15 minPersonalClaude
Create health and exercise notes result

1. Describe the task

Claude on your desktop can research exercises for specific needs—physical therapy, general fitness, injury recovery, or flexibility—and create structured routines saved directly to your Notes app. Instead of piecing together advice from multiple websites, you get organized programs you can reference during workouts.

Tell Claude what you're working on, any limitations or goals, and what format would help you follow through.

I've been dealing with knee pain, and my doctor recommended I strengthen the muscles around it. I'd like to research appropriate exercises and create a routine I can do on my own.

Save this to my Notes app as "Knee Strengthening Routine" so I can pull it up on my phone while I'm exercising. I want to show it to my physical therapist next week to make sure I'm on the right track.

Format for Apple Notes on my phone. Use HTML <br> tags in order to create natural line breaks. Use abbreviations and keep it scannable - clear headers, quick reference info only, cut verbose explanations. Optimize for mobile, not desktop.

2. Give Claude context

Claude can search the web for current exercise information and physical therapy best practices, then saves the routine directly to your Notes app where it syncs across all your devices.

Required context

The Notes connector is a desktop extension: it runs in the Claude desktop app on a Mac, where Claude reads and writes the Apple Notes app on your computer; with Notes syncing over iCloud, the routine shows up on your iPhone too.

Connect your Notes app in Settings > Connectors > Browse connectors > Desktop extensions so Claude can save content directly—no downloading or manual copying required.

Read and Write Apple Notes
A desktop extension of the Claude app on a Mac — enable it under Desktop extensions once the app is installed.
Connect

Optional context

Turn on Web Search to provide Claude the ability to browse online for recent information.

3. What Claude creates

Claude searches for current exercise information and physical therapy best practices, and then structures findings into a clear routine saved directly to your Notes app. You can reference it across devices or during workouts and healthcare appointments.

I've researched knee-strengthening exercises from physical therapy sources and created a complete routine for you.

Research Summary

Based on current PT guidance for medial knee pain, I found exercises targeting the quadriceps, hamstrings, and hip stabilizers—all crucial for knee support. These are specifically chosen to be low-impact and safe for people with existing knee discomfort when done with proper form.

✓ Saved to Apple Notes as "Knee Strengthening Routine"

Your routine is ready to pull up on your phone. It includes 6 low-impact exercises targeting quads, hamstrings, and supporting muscles, with a warm-up and cool-down. Everything's abbreviated and formatted for quick reference while you're exercising.

The routine starts conservatively (3× weekly) with built-in progression for weeks 3-5+. I included a checkbox for your PT appointment date so you can fill that in.

4. Follow up prompts

Continue the conversation with Claude to refine, expand, or explore further.

Create a progress tracker

Build a spreadsheet to log workouts and track improvement over time. Claude can create a structured log with dates, exercises, reps, pain levels, and notes—making it easy to see patterns and share progress with your PT.

Create an Excel spreadsheet to track this routine. Include columns for date, each exercise with sets/reps, pain level before and after (1-10 scale), notes about how it felt, and any modifications I made. Add a summary sheet that calculates weekly totals and shows progress trends over time.

Learn the science behind it

Understand what's actually happening in your knee and why it hurts. Claude can research the biomechanics, explain which structures are involved in your injury, and show how each exercise targets specific problems.

Explain the anatomy of patellar tendinitis—what structures are damaged, why do they get inflamed, and what's the mechanical problem causing pain? Then show me how each exercise in this routine addresses a specific part of the issue. I want to understand what I'm fixing, not just follow instructions.

Adapt the routine as you improve

Modify exercises when they become too easy or your situation changes. Claude can progress the difficulty, swap exercises that aren't working, or scale back if you're experiencing setbacks.

These exercises are getting easier—I can do the full sets without much effort now. Progress this routine to the next level: harder variations, more resistance, or additional exercises that build on what I've mastered. Keep it appropriate for continuing knee rehab.

5. Tricks, tips, and troubleshooting

Formatting for Notes

Keep in mind the notes app needs different structure than a normal file output. For better formatting when creating content for Apple Notes, ask Claude to use HTML breaks for spacing between lines and sections, abbreviations to keep things brief, and to prioritize quick reference information, so the content is easily viewable on mobile formats.

Always consult healthcare providers first

Claude researches exercise information from reputable sources, but this doesn't replace medical advice. Before starting any routine—especially for injury recovery or pain management—show it to your doctor or physical therapist. They can confirm exercises are appropriate for your specific condition, suggest modifications based on your assessment, and warn you about movements to avoid. Think of Claude's research as a starting point for discussion with your healthcare team, not as a replacement for professional guidance.

6. Ready to try for yourself?

Whether you're recovering from injury, building strength, or just trying to move better, Claude helps you research and structure exercise advice into organized routines you'll actually use.