Loading

Create sales reports

Pull metrics from your CRM, analyze trends, and generate polished reports with data visualizations and strategic insights—all without manual data formatting.

15 minSalesClaude.ai

1. Describe the task

Claude's ability to pull live data from your CRM and synthesize it with your business context enables you to generate full reports in minutes.

Connect your CRM and tell Claude what timeframe, metrics, and segments you want analyzed. Describe your audience and any specific questions the report should answer.

I need a Q4 sales report for our exec team meeting next week. Pull October through December from HubSpot.

Show me:

  • Total revenue vs Q3—how much did we grow, and was it from more deals or bigger deals?
  • Break it down by segment: Enterprise, Mid-Market, and SMB. For each one, show revenue, number of deals, and win rate
  • How long are sales cycles taking now compared to Q3?
  • Current pipeline value and health
  • Top 3 reps by revenue with their numbers
  • What's actually working and what needs to change

Create this as a professional document with clean serif fonts, information dense with tight spacing, proper text hierarchy, and embedded charts PNGs that seamlessly integrate into the layout as opposed to looking pasted in. Use proper business style. Opt out of using your default styles.

2. Give Claude context

Connect your CRM using connectors so Claude can pull current sales data directly, eliminating manual exports and ensuring the report reflects your latest metrics.

Required context

In Settings > Capabilities, find and enable your HubSpot connector. Once connected, Claude can read sales data and pull metrics on demand without you exporting files or copying data manually. Add any additional context your CRM doesn't capture to help Claude conduct analysis more tailored to your business.

HubSpot
Connect
Browse all connectorsOpen in Claude
Q4 Sales Goals documentFILE

3. What Claude creates

Claude analyzes your sales performance data to create a document with an executive summary, data tables showing key metrics with visual indicators, segment-by-segment breakdowns, trend analysis, and actionable recommendations.

I pulled your Q4 data from HubSpot and created a professional sales report. Here's what stands out:

The numbers:

  • Revenue: $2.8M (up 18% from Q3)
  • 47 deals closed, $59,500 average value
  • Enterprise drove 62% of revenue—that's where the momentum is
  • Sales cycles got 8 days faster
  • SMB win rates dropped from 24% to 19%—this needs attention

What's in the report:

  • Executive summary with the key takeaways
  • Revenue trend chart showing the month-by-month climb
  • Segment comparison bar chart (Enterprise, Mid-Market, SMB)
  • Metrics table showing Q4 vs Q3 with color coding
  • Analysis of what's working and what's not
  • Top 3 rep performance
  • Specific recommendations for Q1

View your sales performance report

The report is professionally designed and ready to download and edit. You can share it directly or ask me to adjust the visualizations or analysis.

4. Follow up prompts

Continue the conversation with Claude to refine, expand, or explore further.

Test your understanding

After generating the report, ask Claude to question you on the findings. This ensures you've absorbed the analysis and understand the overall picture.

Quiz me on the findings from this report like your manager. In addition to just the numbers, test me with questions about trends, what's driving them, and why it matters.

Combine internal data with external intelligence

Enable Research and request market context for Claude to compare your data with current market intelligence.

Pull my metrics, then research industry benchmarks for SaaS companies our size. How do we compare on win rate and sales cycle?

Deep dive by segment

After reading the report, zoom in on an area of particular interest to analyze specific findings and implications.

Take the Enterprise segment data and create a detailed analysis document. Break down performance by rep, identify which industries or company sizes are converting best, and analyze deal characteristics for our highest-value wins. I want to understand what's making Enterprise work so we can replicate it.

5. Tricks, tips, and troubleshooting

Request professional formatting

Ask Claude for "professional design" or "sophisticated formatting" and specify you want documents with visual hierarchy, strategic color accents, and proper whitespace. Claude can generate charts and graphs directly from your numbers and embed them into your report, so trends and comparisons are immediately visible without switching to separate files. You can also request companion spreadsheets with editable charts and visualizations that refer to the data in your document.

Stay current with live information

Unlike uploaded CSV files (static snapshots), connectors allow Claude to access current data from your tools. Ask Claude to pull the latest Q4 data from HubSpot whenever you need an update, and generate a report with the latest numbers without re-exporting files.

Expand analysis across tools

If you store market research in Google Drive or track initiatives in Asana, add those connectors so Claude can correlate additional factors with sales performance. For example: pull competitive intelligence from Drive while analyzing win rates to understand what's influencing deals, or cross-reference Asana milestones with pipeline velocity to see how product launches affect sales momentum.

6. Ready to try for yourself?

Connect your CRM, describe the information you need to display, and let Claude handle the analysis and formatting work.