Loading

M&A diligence

Material issues flagged and the diligence summary drafted, every line cited to the source document.

15 minLegalClaude Cowork
Loading

Set up

Try a plugin

The Corporate Legal plugin ships with /diligence-issue-extraction, /tabular-review, and other M&A skills as a starting point, already structured to walk a data room, pull the provisions that matter on a change of control, and cite every finding back to its source document. It's one of twelve practice-area plugins for legal teams. If your admin manages plugins and it's not available yet, skip this step. The prompt below works without it.

Corporate LegalRuns M&A diligence at scale with cited tabular review, builds disclosure schedules and closing checklists, drafts board consents and minutes in house format, and tracks entity compliance deadlines across jurisdictions.
Add
/diligence-issue-extractionRead VDR documents and extract issues per house categories and materiality thresholds, producing findings in house memo format.
Open in Claude
/tabular-reviewTabular review — one row per document, one column per data point, every cell cited to source.
Open in Claude
/material-contract-scheduleBuild the material contracts disclosure schedule from diligence findings, applying the purchase agreement’s Material Contract definition and formatting per the agreement’s schedule format.
Open in Claude
/cold-start-interviewHouse cold-start interview (request list and prior memo), with a per-deal pass for deal-specific context.
Open in Claude

Connect your tools

Claude is more powerful when it works directly with your systems. You control permissions and access. Learn about tool access.

Add a connector for each tool you want Claude to use.

Box
Read the data room directly so diligence runs against the indexed document set, not a downloaded zip.
Connect
Datasite
Read the deal room itself so every contract, consent, and schedule in the index is in scope.
Connect
iManage
Write the document index, issues list, and diligence summary back to the matter workspace.
Connect
Microsoft 365
The document index lands as Excel and the diligence summary as Word, ready for the deal team.
Connect

Set the working folder

Put the diligence request list and your summary template in one folder on your machine, then in the Claude desktop app choose Add folder and select it. Save it as a project so your request list, instructions, and memory stay attached as new documents land in the data room — Claude reads from the connected room and writes the index and summary back to the folder.

Deals / Project-Silvern
diligence-request-list.docxMay 9, 202646 KB
diligence-summary-template.docxFeb 3, 202652 KB
In Cowork’s chat bar:Deals / Project-Silvern

The prompt

Copy this into Claude

Read every document in the connected data room. Categorize each by type, then for the material contracts extract counterparty, term, change-of-control, assignment, and consent provisions. Flag the material issues and draft the diligence summary with a citation back to the source document and section for every entry.

Deals / Project-Silvern

Why this works

Prompt

Categorize first, then extract. Sorting the room by document type means the extraction step runs only on the material contracts, so the issues list isn't buried in noise.

Prompt

Name the provisions that matter. Change-of-control, assignment, and consent are the deal-triggering terms, so the index is actionable instead of exhaustive.

Prompt

Require a citation for every entry. The deal team can click through to the source document and section to verify each finding before it goes into the summary.

Source

Read the room directly. The Box or Datasite connector means the review is run against the live index, so late uploads aren't missed.

Get a better draft

Practice

Add an example to match. Drop a prior diligence summary you like into the folder and Claude matches your structure and headings.

Practice

Ask it to flag uncertainty. Add "flag anything you're not confident about" so you know which entries to verify first.

Make Claude work for you

Tell Claude your own rules for this task, such as your summary format and the provisions you flag on every deal, then save what you've done as a skill of your own. A few minutes of conversation and it runs with your standards from then on.

Make what we've done in this task so far into a skill called /data-room-review.

Deals / Project-Silvern

Review the skill, and save it if Claude hasn't already.

Make it repeatable

Share it as an artifact

A diligence summary is stale the moment the seller uploads another folder. Ask Claude to publish the document index and issues list as an artifact and the deal team has one link.

Publish the document index and material-issues list as an artifact for the deal team. Re-run it against the connected data room and keep a short "what's new since the last run" note at the top.

Deals / Project-Silvern

Re-run it as the room fills

New documents land in the data room every day during diligence. Ask Claude to set up a scheduled task, or open Scheduled in the sidebar, and /data-room-review re-runs each morning so the index and issues list stay current.

Set up a scheduled task that runs daily at 7am during the diligence window: re-run /data-room-review against the connected data room, update the document index and issues list, and note what's new since yesterday at the top.

Deals / Project-Silvern
Scheduled taskActive
Data-room diligence refresh

Runs /data-room-review against the connected data room, updates the document index and issues list, and notes what's new since the last run.

Every day at 7am during the diligence windowOpen in Claude

To use a folder on your computer during a scheduled task, keep your computer on and awake with the Claude desktop app open so Claude can access it.

Share with your teammates

Your /data-room-review skill now carries your request list, your summary format, and the provisions you flag on every deal. Share it so the corporate team runs the room the same way, and the issues list reads consistently no matter who picks up a folder.

Going forward