Loading

Debate practice with feedback

Test your ideas against opposing views through an interactive tool where you defend your position and get real-time pushback.

15 minPersonalClaude

1. Describe the task

Claude takes your position and can research opposing viewpoints at depth. It can then turn that research into an interactive practice environment where you test your responses and get immediate feedback.

Tell Claude your debate topic and any arguments you've already encountered. Ask it to create an interactive simulator and specify you want performance feedback after each round.

I have a debate coming up and need to prepare. I want to be able to state my topic and position, then get challenged with real counterarguments and evidence so I can test my responses.

Can you create an artifact where I can practice debating any topic against the strongest possible opponent? Make it genuinely tough - I need practice against the best case for the other side, not weak strawman arguments.

The artifact's design should be offwhite with grayscale foundation with desaturated watercolor punctuation and analog fidelity through blueprint grids and paper textures. Think editorial refinement meets architectural drawing with transparency modulation, atmospheric zoning, and layered warmth.

2. Give Claude context

Enable the right capabilities for Claude to build interactive tools.

Required context

The first time the artifact uses Claude, you see a request and choose whether to allow it.

Allowing it lets the artifact use Claude's reasoning—your debate simulator will generate counterarguments and evaluate your responses in real-time, all within the tool itself.

3. What Claude creates

Claude researches the strongest intellectual opposition to your position, then creates an interactive practice simulator where you defend your arguments against a challenging opponent. The artifact uses Claude's API to generate intelligent counterarguments in real-time, evaluate your responses, and adapt the difficulty based on your performance.

Done! I've created a Debate Practice Simulator (React Artifact).

This Simulator has three phases:

Research Phase:

  • Claude generates a research brief analyzing the 3 strongest opposing arguments with evidence
  • Creates an intelligent opponent persona that genuinely believes the opposing view

Practice Interface:

  • Visual performance dashboard tracking strong arguments, weak responses, and dodged questions
  • Opponent challenges presented in cards with torn-paper aesthetic and flame icon
  • Response input with paper-grain texture and organic focus effects
  • Real-time evaluation from Claude analyzing your logic, evidence, and rhetoric
  • Adaptive difficulty that presses harder on dodges and acknowledges strong points

Analysis Phase:

  • Performance breakdown with color-coded statistics across all three rounds
  • Round-by-round history showing each challenge, your response, and evaluation
  • Opposition research brief displaying Claude's analysis of the strongest counterarguments

View your interactive debate artifact

4. Follow up prompts

Continue the conversation with Claude to refine, expand, or explore further.

Analyze your weaknesses

Get detailed feedback on where your arguments fell short

Review my responses from the practice session. From each weak point you identified, explain: (1) why it was weak, (2) what assumption I made that was flawed, (3) show how a skilled debater would have exploited that gap, and (4) a stronger version of what I could've said.

Create response cards for predictable questions

Identify the 5-10 topics or questions you're most likely to get and prepare strong answers. Claude can predict common challenges based on your position, then help you craft concise responses you can practice until they're natural.

Based on my position, what are the 5 questions I'm most likely to get asked? For each one, draft a 30-second response that directly answers the question, uses evidence, and doesn't sound rehearsed. I want to practice these until they feel conversational.

Handle specific rhetorical tactics

Prepare for the ways opponents actually derail arguments—emotional appeals, false equivalencies, moving goalposts. Claude can simulate these tactics and show you how to redirect without appearing defensive or dismissive.

My opponent tends to pivot to emotional stories when data doesn't support their position. Practice that scenario—when I present evidence, respond with an emotional anecdote that sounds compelling. Then show me how to acknowledge the story while returning to the actual question without seeming cold.

5. Tricks, tips, and troubleshooting

Ask for the research first, then practice

Don't jump straight into the practice tool. Say: "Show me the research brief first, then create the simulator." This gives you time to understand the strongest opposing arguments before you start defending your position.

Customize the artifact's design

To add unique styling to your debate artifact, tell Claude about your favorite brands, design works, or aesthetic preferences—or paste in code snippets from designs you like.

Artifacts that use Claude

This debate simulator uses Claude within the tools in real-time, so the opposing arguments adapt to your specific position, generating intelligent counterarguments on demand—not pre-written responses. Learn more about artifacts that use Claude.

6. Ready to try for yourself?

Practice against the strongest opposition before the real debate—Claude researches counterarguments and builds you an interactive tool that shows exactly where your reasoning breaks down.