Loading

Design spec from scattered threads

One review-ready spec from threads, notes, and screenshots.

10 minDesignClaude Cowork
Loading

Set up

Try a plugin

The Design plugin ships with /design-handoff and other research and structuring skills as a starting point, already shaped to the section order most design reviews expect. If your admin manages plugins and it's not available yet, skip this step. The prompt below works without it.

DesignAccelerate design workflows — critique, design system management, UX writing, accessibility audits, research synthesis, and dev handoff. From exploration to pixel-perfect specs.
Add
/design-handoffGenerate developer handoff specs from a design.
Open in Claude
/research-synthesisSynthesize user research into themes, insights, and recommendations.
Open in Claude

Connect your tools

Claude is more powerful when it works directly with your systems. You control permissions and access. Learn about tool access.

Add a connector for each tool you want Claude to use.

Slack
Read the project channel and DM threads where the real decisions were made.
Connect
Notion
Pull the meeting notes and PRD draft and write the finished spec back to the project page.
Connect
FigmaOptional
Reference the exploration frames and pull the screenshot annotations into the spec.
Connect

Set your working folder

Drag the files you'll use (exported Slack threads, meeting notes, the screenshots people kept pasting) into one folder on your machine, then point Claude at it. Claude reads from it and writes the assembled spec back to it. If you write specs regularly, create a project from that folder so your spec template, instructions, and memory stay attached.

Design / Checkout-Redesign
slack-export-checkout.txtApr 25, 202662 KB
kickoff-notes.docxApr 18, 202624 KB
current-flow-screens.pngApr 18, 20261.1 MB
In Cowork’s chat bar:Design / Checkout-Redesign

The prompt

Copy this into Claude

Assemble everything in this folder into a single design spec. Structure it as problem, goals, constraints, proposed solution, open questions, and out of scope. Quote the source for any decision already made and flag anything contradictory.

Design / Checkout-Redesign

Why this works

Prompt

Name the section order. The output matches the review template, no reshuffling.

Prompt

Ask it to cite its sources. Nobody re-litigates what was already settled in Slack.

Prompt

Flag contradictions explicitly. Conflicts surface before the review, not during it.

Source

Put all the context in one place. Threads, notes, and screenshots all carry equal weight.

Get a better draft

Practice

Add an example to match. Drop an example you like into the folder and Claude matches your structure and voice.

Practice

Ask it to flag uncertainty. Add "flag anything you're not confident about" so you know where to look first when you review the draft.

Make Claude work for you

A plugin skill is a starting point. Customize it with your own practices and expertise, or save what you've done as a skill of your own. A few minutes of conversation and it runs with your standards from then on.

Make what we've done in this task so far into a skill, or edit the /design-handoff skill with my feedback.

Design

Make it repeatable

Share it as an artifact

A spec is out of date the moment someone replies in the channel. Ask Claude to publish it as an artifact and the cross-functional team has one link — re-run the skill or schedule it to refresh.

Publish that spec as an artifact for the squad. Keep a "decisions changed since last version" section at the top.

Design / Checkout-Redesign

Run it the morning before every review

Review is on the calendar, the spec should already reflect last night's thread. Ask Claude to set up a scheduled task, or open Scheduled in the sidebar, and set the customized skill to run each morning, re-reading the channel and folder.

Set up a scheduled task for weekdays at 8am: re-read #checkout-redesign and Design/Checkout-Redesign and re-run /design-handoff, updating the spec file and listing any decisions that changed overnight.

Design
Scheduled taskActive
Spec freshness pass

Each weekday at 8am, re-reads the project channel and folder, re-runs /design-handoff, and updates the spec with a list of decisions that changed overnight.

Every weekday at 8 am · re-reads #checkout-redesign and the project folderOpen in Claude

Share with your teammates

Your customized /design-handoff now carries your section order, your decision-log format, and your contradiction flags. Share it so every designer on the team writes specs the same way, and reviewers know exactly where to look no matter who owns the project.

What changes for design review