Loading

Draft a credit memo from spreads and statements with Claude for Excel

Claude pulls the borrower's filings and spreads through the S&P Global connector and reads the underwriting workbook from your deal folder. You take the ratios and exceptions into Claude for Excel to update the model, then bring the writeup into Claude for Word for the credit memo.

15 minFinanceClaude Cowork
Draft a credit memo from spreads and statements with Claude for Excel result

1. Describe the task

The deal goes to committee Thursday. You've got three years of statements in the deal folder, a half-built spread in Excel, a covenant package the relationship manager sent over Friday, and a borrower that doesn't quite look like the last one you underwrote.

Claude pulls the borrower's filings and peer spreads through the S&P Global connector, reads your underwriting workbook from the deal folder, and tells you where the ratios trip your policy thresholds — and which assumptions in the model don't square with what's in the statements. You take that brief into Claude for Excel to update the spread and run the covenants, then open the memo template in Claude for Word. The Excel-to-Word handoff carries the conversation, so Claude already knows which ratios moved when you draft the writeup.

Claude pulls the spreads and runs the ratios; you make the credit decision.

Acme Manufacturing — $25M revolver renewal, committee Thursday. Walk me through the credit before I touch the spread.

Steps:

  • Pull three years of financials and peer spreads from S&P Global
  • Read the underwriting workbook in the deal folder and flag where ratios trip policy
  • Tell me which assumptions in the model don't match what's in the statements
  • Give me a brief I can take into Excel — cell refs, what to change, why

Show me the exceptions before I touch anything.

2. Give Claude context

The ratio analysis and policy check come first, in a conversation with Claude. Claude pulls borrower data through the S&P Global connector and reads your spread. Cell edits happen in Claude for Excel with the workbook open, and that Excel conversation carries into Claude for Word so the memo draft picks up where you left off.

Required context

Drag in the underwriting workbook, the statements, and the covenant package, or give Claude access to the deal folder in the Claude desktop app. Enable the S&P Global connector, listed in Claude as S&P - Deterministic Retrieval. Have the Claude for Excel and Claude for Word add-ins installed — that's where the spread updates and memo drafts happen.

Deal folder
Acme spread workbook
Credit memo template
In Cowork’s chat bar:Deal folder

3. What Claude creates

A brief you can act on: where the borrower stands against policy, which ratios moved since last review, and the exact cells to look at when you open the spread.

Acme Manufacturing — $25M revolver renewal, FY25 review

Where it stands vs. policy

  • DSCR: 1.42x — passes 1.25x minimum, down from 1.68x last review
  • Funded debt / EBITDA: 3.1x — passes 3.5x ceiling, up from 2.4x
  • Fixed charge coverage: 1.18x — fails 1.20x minimum
  • Current ratio: 1.35x — passes 1.20x minimum

2 exceptions to flag for committee

FCCR!D14 — Fixed charge coverage at 1.18x Tripping the covenant by 0.02x. Driver is the new equipment lease ($840K annual) that started in March; rent is now in fixed charges but the lease wasn't in the FY24 base. If you add back one quarter of pre-lease run-rate, FCCR comes to 1.23x. Your call on whether that warrants a waiver request or a covenant reset.

Assumptions!B22 — FY26E revenue growth at 8% Borrower's own forward guidance in the Q4 commentary is "mid-single digits, 4-6%." Your 8% is above their own range. RM notes from the site visit mention a contract with their largest customer is up for rebid in Q2 — not in the model.

In your Excel workbook

With the Claude for Excel add-in installed, paste this into the sidebar with the spread open:

FY25 spread done. FCCR at 1.18x fails 1.20x — driver is the equipment lease. Walk me through FCCR!D14, then build me a covenant cushion view at +/- 5% revenue and +/- 100bp on the lease assumption.

Also flag Assumptions!B22 — my 8% growth is above the 4-6% the borrower guided to. Show me what base/downside looks like at their range.

Once you've signed off on the spread, open the memo template in Claude for Word. The conversation carries from Excel, so the memo draft already knows which ratios flipped and which exceptions need committee narrative.

4. Follow up prompts

Continue the conversation with Claude to refine, expand, or explore further.

Compare to last review

Back in your first conversation, ask what's moved since the last credit cycle.

what changed vs. the FY24 review — leverage, coverage, working capital

Pressure-test an assumption against the call

See if anything in the borrower's own commentary should move a cell.

is my 8% FY26 growth too rich? what did the borrower actually say about the pipeline in their Q4 narrative

Build the downside case

In Claude for Excel, once you've signed off on the base.

build me a downside scenario in a new tab — revenue down 10%, gross margin down 200bp, hold opex flat. show me where covenants break

5. Tricks, tips, and troubleshooting

Ask Claude for the Excel-ready brief

Before you move to Excel, ask Claude for a one-paragraph brief with the cell references and the policy exceptions. Claude for Excel starts its own conversation, so paste the brief there to give it what it needs.

Click the cell reference

When Claude flags FCCR!D14 in the Excel sidebar, click it and Excel jumps to that cell. Check the formula and the inputs before you agree to change anything.

Excel to Word carries the conversation

When you open the memo template in Claude for Word, it already knows which ratios moved and which exceptions you decided to surface. You're not re-explaining the deal — just say "draft the credit summary and the exceptions section."

Save it as a skill

Renewal underwriting is the same loop every cycle. Once it works for one deal, ask Claude to save it as a skill so the next renewal in the portfolio follows the same steps.

6. Ready to try for yourself?

Try it on your next renewal. Give Claude the underwriting workbook and the statements, ask where the borrower stands against policy, and review the exceptions before anything changes.