Loading

Draft clinical trial protocols with Claude

See how clinical development teams can use Claude to draft protocols, flag risky endpoints, and trace findings back to their sources.

3 minClaude
Loading

This video is for illustration purposes only.

1. Describe the task

Most of a protocol comes from your company's documents and prior clinical data on the drug. Claude can draft from those files and use similar trials and FDA guidance as references.

Name the drug, the condition and your planned primary endpoint.

Use the Clinical Trial Protocol skill to draft a Phase 2 protocol for [drug] in [condition] from the attached files. Follow our template and save the draft as a Word document.

Our planned primary endpoint is [endpoint]. Before you draft, check it against similar trials and FDA guidance. List any risks and alternatives, and cite your sources. Then wait for me to confirm the endpoint and sample size assumptions.

2. Give Claude context

Required context

Attach your internal documents on the drug, prior clinical data and all preclinical data, including toxicology. Leave out personal health information. Add your protocol template as a Markdown (.md) file.

Then add the sample skill and the Clinical Trials connector, which searches ClinicalTrials.gov. The skill needs code execution and web search. Review the README section before you use it.

Optional context

Add the PubMed connector so Claude can search published studies.

3. What Claude creates

Claude can check your endpoint against similar trials and FDA guidance, then list risks and alternatives.

After you confirm the endpoint and sample size assumptions, Claude can draft the protocol using your company's template.

The title page and synopsis of a Phase 2 protocol draft

For illustration purposes only. The company, drug and data are fictional.

4. Follow up prompts

Compare eligibility criteria

Claude can read each trial's full criteria on ClinicalTrials.gov.

Compare our eligibility criteria with those of the similar trials you found. Show where ours are stricter, and cite each trial's NCT number.

Calculate power for a smaller effect

An effect size from a small Phase 1 cohort may be an overestimate.

How does our power change if the effect is smaller than we assumed?

Claude shows power of 90%, 77% and 58% for effects of 3.0, 2.5 and 2.0 points

For illustration purposes only.

5. Tricks, tips, and troubleshooting

Get the research without a draft

If you haven't chosen a design, ask Claude to use the skill in Research Only mode. Claude can summarize its research and suggest a study design. You can continue to a full protocol afterward.

Ask Claude to link and quote the FDA guidance it uses so you can check the original. Claude may miss relevant documents, so search the FDA's guidance too.

Have your experts review the draft

The draft is not medical, legal or regulatory advice. Get clinical, regulatory and legal review, and have a biostatistician confirm the sample size.

6. Ready to try for yourself?

Attach your files and send the prompt with your own drug, condition and endpoint.