Loading

Draft investment memos

Generate investment memos from platform data, formatted to match your firm's structure and requirements.

15 minFinanceClaude
Loading

1. Describe the task

Claude can connect directly to your financial tools, letting you query using natural language and receive analysis with source citations. Instead of opening multiple browser tabs to gather data, copying metrics into spreadsheets, and then formatting a Word document from scratch, you can request the complete workflow in one conversation.

Tell Claude which company you're evaluating, what metrics drive your investment decision, and what deliverable format you need.

I'm evaluating CloudBridge Technologies (ticker: CLDG) for a potential equity investment and need an initial memo for our IC meeting next week.

Pull the data I need: Using Daloopa, get CloudBridge's revenue, operating margins, and free cash flow for the last 12 quarters, plus their segment revenue breakdowns. Using Kensho, identify who CloudBridge lists as competitors in their SEC filings and pull revenue growth and margins for those competitors. Also get CloudBridge's key business relationships and major customers.

Analyze this: Calculate cloud platform segment growth versus overall company growth. Determine free cash flow conversion rate. Compare margins year-over-year. Benchmark CloudBridge against the competitors we identified. Flag customer concentration risks.

Create a professional investment memo in Word format: executive summary with recommendation, business overview with segment analysis, financial performance highlighting trends, competitive positioning, valuation assessment, and key risks. Use IC-ready formatting.

2. Give Claude context

Connect your data platforms so Claude produces memos with current data rather than requiring manual metric gathering from multiple sources.

Required context

Use connectors to give Claude access to financial data providers. Browse through the connector library in your settings to find tools from trusted financial partners.

Set up connections to Daloopa for SEC filings and fundamental data, and S&P Global for market intelligence and competitor analysis.

This workflow uses capabilities available to Claude Enterprise customers. Financial data connectors may require existing subscriptions or licenses with the underlying providers.

Optional context

Make sure Web Search is turned on for additional context on the company you are evaluating. If you have the new Claude experience, there's no web search toggle. Claude searches the web when it helps.

Raise the effort level in the model menu, or turn on thinking if your model has that toggle, for better synthesis when combining data from multiple platforms and creating higher-quality document outputs.

3. What Claude creates

Claude pulls data from Daloopa and S&P Global, calculates growth rates and margins, compares performance across competitors, and generates a professional Word document ready for investment committee review.

Perfect! I've retrieved the financial data and created your investment memo:

Data Retrieved:

  • CloudBridge quarterly data: Revenue grew from $1.8B to $2.8B over 12 quarters, operating margins expanded from 37.5% to 41.2%, free cash flow increased from $610M to $915M
  • Segment breakdown: Cloud Platform Services (58% of revenue, 34% growth), Developer Tools (28%, 18% growth), Professional Services (14%, 12% growth)
  • Competitors from SEC filings: DataFlow Inc. and SkyLink Corp.
  • Competitive data: DataFlow growing 19% at 36% margins, SkyLink growing 15% at 28% margins
  • Business relationships: 8 major customers totaling 22% of cloud revenue, largest customer at 5%

Analysis:

  • Cloud Platform segment growing 34% versus 27% overall company growth—driving mix improvement
  • Free cash flow conversion at 33% margin demonstrates capital efficiency
  • Margins expanded 380 basis points YoY, outpacing peers by 5-13 percentage points
  • CloudBridge maintains strongest growth and margin profile among enterprise infrastructure competitors
  • Customer concentration moderate and declining—no single-customer dependency risk

Investment Memo:

View your memo

The document includes executive summary with BUY recommendation and $165 target (28% upside), business overview analyzing segment performance, financial highlights showing margin expansion and cash generation, competitive benchmarking table, valuation using three methodologies, and risk assessment with mitigating factors. Formatted for IC presentation with professional typography and clear visual hierarchy.

4. Follow up prompts

Continue the conversation with Claude to refine, expand, or explore further.

Show source citations for verification

Get specific platform references and data points for every claim in the memo. Claude can trace every number and claim back to its source, showing you exactly where each piece of information came from.

Cite the exact source for each metric—I need to see platform name, date pulled, and which filing or transcript. Show me where the Q3 revenue number came from, which analyst report supports the margin expansion claim, and the specific competitor data points.

Expand on the valuation methodology

Add detailed calculations and assumptions to support your price target. Claude shows the underlying math and how your valuation changes under different scenarios.

Show me the DCF math step-by-step: revenue assumptions, margin projections, discount rate, terminal value. Then create a sensitivity table showing how the target price changes if growth rates or margins differ from base case by 5 percentage points.

Transform into presentation format

Convert your written memo into slides for your committee meeting. Claude restructures your content and creates charts to illustrate key findings.

Convert this analysis into a 6-slide PowerPoint: title slide with recommendation, business model overview, competitive comparison with charts, financial performance trends, valuation summary, and investment thesis. Visualize trends with visual elements, like graphs and charts.

5. Tricks, tips, and troubleshooting

Use specific and clear instructions

Claude has access to vast amounts of financial data when connected to multiple tools and sources. Without specific references in your prompt, you may receive more data than needed or miss specific, critical metrics. Provide clear direction to ensure Claude returns the information required for your analysis, saving time and improving accuracy.

Download the actual memo, not just the preview

The in-chat preview may not show the final typography, spacing hierarchy, and formatted tables that the document has. Open the file to see—and continue editing—the complete output.

Match effort and model to task complexity

Start with your default model. If the memo falls short, raise the effort level first, then switch to a more capable model if it still falls short. For quick jobs like brainstorming or simple formatting, lower the effort level first, then try a less capable model if you still want faster answers. Change the model and effort level in the model menu, next to the send button. To learn more, see Choosing a Claude model for knowledge workers.

Unlock specialized capabilities

In addition to the ability to connect to financial data tools, Claude for Financial Services adds expanded services. In addition to financial data connections, receive specialized Skills for institutional-grade analysis and frameworks, such as those for financial analysis or valuation. Also receive expert implementation support through tailored onboarding, training, and best practices.

6. Ready to try for yourself?

Financial workflows that once required hours of data gathering and manual document formatting now collapse into focused conversations. Test the approach with one company evaluation to calibrate how Claude handles your specific analytical needs.