Loading

Draft your reports' performance reviews

A grounded review draft with linked evidence, per report.

10 minEngineeringClaude Cowork
Loading

Set up

Try a plugin

The Human Resources plugin ships with /performance-review as a starting point, already structured to gather a report's work for the period and draft the review against your framework. If your admin manages plugins and it's not available yet, skip this step. The prompt below works without it.

Human ResourcesStreamline people operations — recruiting, onboarding, performance reviews, compensation analysis, and policy guidance. Maintain compliance and keep your team running smoothly.
Add
/performance-reviewStructure a performance review with self-assessment, manager template, and calibration prep.
Open in Cowork
/people-reportGenerate headcount, attrition, diversity, or org health reports.
Open in Cowork

Connect your tools

Claude Cowork is more powerful when it works directly with your systems. You control permissions and access. Learn about tool access.

Navigate to Customize → Connectors in Cowork to set up.

GitHub
Pull each report's merged PRs, reviews given, and incidents responded to over the period.
Connect
Slack
Surface the threads where they led, unblocked a teammate, or drove a decision.
Connect
LinearOptional
List the projects and epics they shipped and the cycle outcomes they owned.
Connect

Set your working folder

Drag the files you'll use (your career framework, the review template, last cycle's reviews, your team roster) into one folder and point Cowork at it. Cowork reads the framework from there and writes one draft per report back to it. Create a Cowork project from that folder so your framework and your writing voice stay attached.

Reviews / 2026-Q1
eng-career-framework.pdfJan 12, 2026220 KB
review-template.mdJan 12, 20262 KB
team-roster.mdApr 1, 20261 KB
In Cowork’s chat bar:Reviews / 2026-Q1

The prompt

Copy this into Claude Cowork

I'm writing quarterly reviews for my reports. For each engineer in my team list, draft the review in our framework with evidence linked for every claim, drawing on their work this quarter and their last review's growth areas. Flag where I need to add my own judgment; do not write the rating.

Reviews / 2026-Q1

Why this works

Prompt

Require evidence for every claim. The draft is defensible in calibration; nothing rests on vibes.

Prompt

Include prior context to show progress. The review tracks progress, not just a snapshot of this quarter.

Prompt

Keep judgment calls yours. Saying the rating is yours to make tells Claude where its job ends. The draft gathers and organizes the evidence, then stops.

Source

Give it your review framework. Every draft maps to your levels and your competencies, not a generic ladder.

Get a better draft

Practice

Add an example to match. Drop an example you like into the folder and Cowork matches your structure and voice.

Practice

Ask it to flag uncertainty. Add "flag anything you're not confident about" so you know where to look first when you review the draft.

Make Cowork work for you

A plugin skill is a starting point. Customize it with your own practices and expertise, or save what you've done as a skill of your own. A few minutes of conversation and it runs with your standards from then on.

Make what we've done in this task so far into a skill, or edit the /performance-review skill with my feedback.

Reviews

Make it repeatable

Run it at the start of every cycle

The evidence packet should be ready before review season opens. Type /schedule or open Scheduled in the Cowork sidebar, and the customized skill builds the drafts as soon as the quarter folder appears.

/schedule Every Monday at 9am, if a new quarter folder exists under Reviews, run /performance-review for everyone in team-roster.md and write each draft to Reviews/<quarter>/<name>.md.

Reviews
Scheduled taskActive
Quarterly review drafts

When a new quarter folder appears, runs /performance-review for each report against GitHub, Linear, and Slack and writes evidence-linked drafts to the cycle folder.

Every Monday at 9:00amOpen in Cowork

Share with your teammates

Your customized /performance-review now carries your career framework, your evidence sources, and your tone. Share it so every manager in the org drafts against the same ladder, and calibration compares apples to apples.

What changes for review season