Loading

Engagement survey to action plan

Top themes, supporting quotes, and a 30-day action plan.

10 minHRClaude Cowork
Loading

Set up

Try a plugin

The Human Resources plugin ships with /org-planning and other org-health skills as a starting point, already structured to cluster open text, weight by frequency, and draft an action plan. If your admin manages plugins and it's not available yet, skip this step. The prompt below works without it.

Human ResourcesStreamline people operations — recruiting, onboarding, performance reviews, compensation analysis, and policy guidance. Maintain compliance and keep your team running smoothly.
Add
/org-planningHeadcount planning, org design, and team structure optimization.
Open in Claude
/people-reportGenerate headcount, attrition, diversity, or org health reports.
Open in Claude

Connect your tools

Claude is more powerful when it works directly with your systems. You control permissions and access. Learn about tool access.

Add a connector for each tool you want Claude to use.

SlackOptional
Read the open-ended responses dropped in the survey channel so nothing handwritten gets missed.
Connect
Gusto
Pull headcount and team structure so themes break down by org, tenure, and manager.
Connect
Google Drive
Connect

Set your working folder

Drag the files you'll use (the raw survey CSV, the org roster for segmentation, last cycle's brief) into one folder on your machine, then point Claude at it. Claude reads from it and writes the People brief and action plan back to it. If you run engagement each quarter, create a project from the parent engagement folder so prior cycles and your anonymization rules stay attached.

People / engagement-Q2
engagement-q2-export.csvApr 20, 2026612 KB
org-roster-apr.csvApr 1, 202634 KB
q1-people-brief.docxJan 28, 202652 KB
In Cowork’s chat bar:People / engagement-Q2

The prompt

Copy this into Claude

Theme the open-text survey responses, segment by team and tenure where the data allows, and separate loud-minority comments from broad signal. Output a one-page People brief: the top three themes, two or three supporting quotes per theme, and a draft 30-day action plan for each. Never attribute a quote to an individual.

People / engagement-Q2

Why this works

Prompt

State the privacy rule explicitly. "Never attribute a quote to an individual" tells Claude to leave names off quotes.

Prompt

Say how to weight the responses. "Loud-minority from broad signal" tells Claude to weight a theme by how many distinct respondents raised it, not how forcefully a few wrote about it.

Prompt

Ask for an action per theme. Asking for "a draft 30-day action plan for each" turns the readout into something a leader can commit to in the meeting, not a finding to file.

Source

Let the working folder supply context. The raw export and the org roster sit in the working folder, so team and tenure cuts come from your real structure and the brief is saved next to the source data.

Get a better draft

Practice

Add an example to match. Drop an example you like into the folder and Claude matches your structure and voice.

Practice

Ask it to flag uncertainty. Add "flag anything you're not confident about" so you know where to look first when you review the draft.

Make Claude work for you

A plugin skill is a starting point. Customize it with your own practices and expertise, or save what you've done as a skill of your own. A few minutes of conversation and it runs with your standards from then on.

Make what we've done in this task so far into a skill, or edit the /org-planning skill with my feedback.

People / engagement-Q2

Make it repeatable

Run it every survey cycle

Surveys close on the same cadence each quarter. Ask Claude to set up a scheduled task, or open Scheduled in the sidebar, and the customized skill runs against the newest export and writes the brief and action plan to that quarter's folder.

Set up a scheduled task for every Monday at 9am: if a new export is in People/engagement-<quarter>, run /org-planning against it and write the People brief and action plan to that folder.

People
Scheduled taskActive
Quarterly engagement brief

Runs /org-planning on the newest export in People/engagement and writes the one-page brief and 30-day action plans to that quarter's folder.

Every Monday at 9:00amOpen in Claude

Share with your teammates

Your customized /org-planning now carries your anonymization rules, your segment thresholds, and your action-plan format. Share it so HRBPs across the org produce the same shape of brief, and leaders see consistent readouts whether the survey ran in Lattice, CultureAmp, or a Google Form.

Going forward