Loading

Evaluate a company from the science to the balance sheet

Claude Opus 5.5 runs due diligence across SEC filings, clinical trial data, and patent documents at once, evaluating the science, modeling the financials, and catching where one contradicts the other.

15 minFinanceClaude

1. Describe the task

Opus 5.5 reads across SEC filings, trial protocols, and patent documents simultaneously, reasoning through the dependencies between them. It catches where one document contradicts another — a risk factor in the 10-K that doesn't match revenue assumptions in the 10-Q, or an undisclosed regulatory requirement that changes the timeline.

State the decision your analysis feeds, name the documents Claude will work from, and spell out the deliverables you expect back. The prompt below does all three, then adds a boundary: it anchors on the Phase III readout, lists the five filings, asks for a research memo and a downloadable model, and tells Claude to stay inside the uploaded documents rather than estimating around them.

I'm evaluating Meridian Therapeutics (~$4B mid-cap biotech) ahead of their Phase III readout. I've uploaded the 10-K, 10-Q, proxy, trial protocol, and patent filings.

Evaluate the science and trial design. Build a risk-adjusted pipeline valuation. Flag anything in the filings that contradicts management's guidance or earnings narrative. Model the downside scenarios I should be stress-testing. Work only from the documents I've uploaded; where the filings don't support a number, say so instead of estimating.

Produce a research memo and a downloadable model. Tell me what I should be worried about that I haven't asked about.

2. Give Claude context

Upload all five documents together: the 10-K, 10-Q, proxy, trial protocol, and patent filings. What Claude gives you back is mostly determined by what you give it to read, so spend your effort assembling the complete filing set rather than polishing the wording of the ask. The buried finding in the memo below only surfaces because the 10-K and the 10-Q are in context at the same time.

Required context

SEC filings (10-K, 10-Q, proxy)PDF
Clinical trial protocolPDF
Patent filingsPDF

Optional context

If your filings are already on your computer, the Claude Desktop app can read them directly from a folder rather than uploading individually.

The effort level in the model menu sets how deeply Claude reasons. For multi-document financial analysis, it's worth raising.

3. What Claude creates

Claude produces an integrated research memo, a downloadable financial model, an interactive scenario dashboard, and a patent cliff timeline. Opus 5.5 reads across all five documents simultaneously, and one finding it surfaced on its own is the kind of detail that could change the risk assessment.

Research memo: Meridian Therapeutics

1. Mechanism and Phase II signal

MRD-4420 is a selective JAK1 inhibitor targeting the IL-6/STAT3 axis in rheumatoid arthritis. The selectivity matters — first-generation JAK inhibitors hit multiple isoforms, triggering the 2021 FDA boxed warning. Phase II showed ACR50 response rates of 48% vs. 32% for adalimumab (n=340), clinically meaningful but not powered for cardiovascular safety.

2. Phase III risk

The superiority design (n=1200) requires wider margins than non-inferiority. At the Phase II effect size, power is ~88%. If the effect attenuates 25% (common in Phase II-to-III transitions), power drops to ~62%.

3. Buried regulatory finding

Page 187 of the 10-K discloses an FDA request for a 52-week cardiovascular safety assessment — not in the original protocol. Cross-referencing the 10-Q, R&D guidance increased $45M without explanation. This likely means an additional safety extension study: 12–18 months added to timeline, $40–50M in costs, pushing earliest revenue to late 2028 vs. management's mid-2027 guidance. At $68M quarterly burn, cash runway narrows from 14 months post-filing to roughly 8.

4. Scenario summary

The model maps three scenarios based on the assumptions above:

Clean data, on-timeline: highest valuation range. Ambiguous data with 6-month delay and dilutive raise: mid-range. Failed superiority with pivot to non-inferiority: lowest range.

Per-share estimates depend on your discount rate, probability weights, and dilution assumptions. Adjust these in the downloadable model below.

Interactive scenario dashboard

[View the scenario dashboard]

Toggle between scenarios and adjust key variables (probability of success, peak sales, discount rate, timeline delay) and watch the valuation recalculate in real time.

Patent cliff and cash runway timeline

[View the timeline]

Core composition-of-matter patent expiration in 2036, method-of-use extension to 2039, mapped against cash runway and projected revenue ramp under each scenario.

[Download: meridian-therapeutics-pipeline-model.xlsx]

Adjustable inputs for all key variables. Changing any assumption recalculates pipeline NPV and dilution scenarios automatically.

Important: Claude is a research tool, not a financial advisor. This analysis surfaces findings and structures scenarios based on the documents and assumptions you provide. All projections reflect those inputs and may not match actual outcomes. Consult a qualified financial professional before making investment decisions.

4. Follow up prompts

The memo is a starting point, not the deliverable. Each follow-up below pushes on something the first pass produced: the evidence behind the buried regulatory finding, the downside decision tree, and the assumptions driving the valuation.

Pull the evidence behind the buried finding

The safety-study finding is an inference Claude built from two separate disclosures. Make it show its work before that finding moves your position.

Show me the exact disclosure on page 187 of the 10-K and the R&D guidance change in the 10-Q that the safety-study finding rests on. Quote both passages, then walk through the inference step by step so I can check it against the filings.

Push the analysis further

Opus 5.5 holds both the science and the financials in context at once, which means it can reason through multi-step problems where a change in one domain cascades into another.

Model what happens if Phase III misses the superiority endpoint by a narrow margin. Walk through the decision tree: does management pivot to non-inferiority? How does that cascade through the timeline, cash runway, and valuation?

Stress-test the model's assumptions

The scenario ranges move with your discount rate, probability weights, and dilution assumptions. Push on the inputs you would defend differently before the model shapes your number.

Rerun the scenario summary with a higher discount rate and a lower probability of success. Which scenario boundaries move the most, and at what inputs does the mid-range case stop holding?

5. Tricks, tips, and troubleshooting

Front-load your context

A missing filing doesn't announce itself. If the trial protocol is left out, the memo's trial-design analysis has nothing behind it; if the 10-Q is missing, nothing can contradict the 10-K's guidance. Attach the complete five-document set in one message before you send the prompt.

Verify the finding before it moves your thesis

Match your verification effort to the cost of being wrong: a variable name in the model can pass on a skim, but a claim that changes your valuation needs to be traced back to its source. Before you act on the safety-study finding, open the 10-K to the cited page and the 10-Q's R&D guidance line and confirm the disclosures say what the memo says they say. The added study, its cost, and the timeline slip are Claude's inference from those two passages, not quoted facts.

Let Claude flag what you missed

Opus 5.5 works through more of the analysis before asking for direction, and it reads across documents in ways that catch what a surface read won't. An instruction like "flag anything that changes the investment thesis" often surfaces findings you didn't know to look for.

6. Ready to try for yourself?

Point the same structure at the company you're evaluating: the decision it feeds, the full filing set, the deliverables you expect. The documents change; the cross-checks don't.