Loading

Explain a variance

The variance narrative, written from the actuals.

10 minFinanceClaude Cowork
Loading

Set up

Try a plugin

The Finance plugin ships with /variance-analysis and seven other close-week skills as a starting point, it already knows how to compare periods and structure commentary. If your admin manages plugins and it's not available yet, skip this step. The prompt below works without it.

FinanceStreamline finance and accounting workflows, from journal entries and reconciliation to financial statements and variance analysis. Speed up audit prep, month-end close, and keeping your books clean.
Add
/variance-analysisDecompose financial variances into drivers with narrative explanations and waterfall analysis.
Open in Cowork
/financial-statementsGenerate financial statements (income statement, balance sheet, cash flow) with period-over-period comparison and variance analysis.
Open in Cowork
/close-managementManage the month-end close process with task sequencing, dependencies, and status tracking.
Open in Cowork

Connect your tools

Claude Cowork is more powerful when it works directly with your systems. You control permissions and access. Learn about tool access.

Navigate to Customize → Connectors in Cowork to set up.

NetSuite
Pull GL detail, AP aging, and trial balances directly from the system of record.
Connect
Google Drive
Read and write spreadsheets, generate slides, and pull supporting docs from Drive.
Connect
Microsoft 365
Build and edit Excel models with working formulas, and draft Word memos and PowerPoint decks.
Connect

Set your working folder

Drag the files you'll use (actuals, prior period, budget, chart of accounts) into one folder on your machine, then point Cowork at it. Cowork reads from it and writes the narrative back to it. If you'll run this every close, create a Cowork project from that folder so instructions, memory, and scheduled runs stay attached to it.

FY26-Close / March
actuals-mar-2026.xlsxApr 2, 202684 KB
actuals-feb-2026.xlsxMar 3, 202681 KB
budget-FY26.xlsxJan 8, 202642 KB
chart-of-accounts.pdfDec 12, 2025118 KB
In Cowork’s chat bar:FY26-Close / March

The prompt

Copy this into Claude Cowork

Draft this month's variance commentary for the monthly review. Compare actuals to last month and to budget, and for every line that moved more than 10% or $50K explain what moved and why, in plain English for a leadership audience. Write it to the close folder.

FY26-Close / March

Why this works

Prompt

Set the threshold. "10% or $50K" is your materiality line, so the narrative covers what matters and skips the rest.

Prompt

Name the audience. "For leadership" tells Claude who's reading. so the same numbers are written with less line-level detail and more interpretation than the audit version would.

Source

Say where the output goes. Name a specific file and Cowork edits it; otherwise it creates the draft in your working folder for you to audit.

Get a better draft

Practice

Add an example to match. Drop last quarter's commentary in the folder and Cowork matches your structure and voice.

Practice

Ask it to flag uncertainty. Add "flag any line where the driver isn't clear from the data" so you know exactly where to dig before the review.

Make Cowork work for you

A plugin skill is a starting point. Customize it with your own practices and expertise, or save what you've done as a skill of your own. A few minutes of conversation and it runs with your standards from then on.

Make what we've done in this task so far into a skill, or edit the /variance-analysis skill with my feedback.

FY26-Close

Make it repeatable

Share it as an artifact

A document is a snapshot. Ask Cowork to publish the same view as an artifact that reads the actuals through a connector, and it becomes a link the CFO can open any time to see the latest numbers. Everyone who opens it connects their own account.

Publish that variance analysis as an artifact for leadership. Have it read the actuals through a connector so it shows the latest numbers each time it opens.

FY26-Close / March

Run it on a schedule

Variance commentary is due the same day every close. Type /schedule in the prompt, or open Scheduled in the Cowork sidebar, and the customized skill runs against the latest actuals automatically.

/schedule Every Monday at 9am, if a new actuals file is in FY26-Close, run /variance-analysis against it and write the draft to that folder.

FY26-Close
Scheduled taskActive
Monthly variance narrative

Runs /variance-analysis against the latest actuals in FY26-Close and writes the draft commentary to the same folder.

Every Monday at 9:00amOpen in Cowork

Share with your teammates

Your customized /variance-analysis now carries your team's standards. Share it so everyone on the close runs the same version, same threshold, same format, same voice.

What changes for close week