Loading

Feedback synthesis to prioritized themes

The five themes that matter, quantified and quoted.

10 minProductClaude Cowork
Loading

Set up

Try a plugin

The Product Management plugin ships with /synthesize-research and other discovery skills as a starting point, already structured to cluster raw signal into themes and rank them. If your admin manages plugins and it's not available yet, skip this step. The prompt below works without it.

Product ManagementWrite feature specs, plan roadmaps, and synthesize user research faster. Keep stakeholders updated and stay ahead of the competitive landscape.
Add
/synthesize-researchSynthesize user research from interviews, surveys, and feedback into structured insights.
Open in Claude
/roadmap-updateUpdate, create, or reprioritize your product roadmap.
Open in Claude

Connect your tools

Claude is more powerful when it works directly with your systems. You control permissions and access. Learn about tool access.

Add a connector for each tool you want Claude to use.

Zendesk
Read support tickets and their tags so product hears what customers are actually saying, verbatim.
Custom connector
Google DriveOptional
Connect

Set your working folder

Drag the files you'll use (the NPS verbatim export, the support ticket CSV, the sales call snippets, the six interview transcripts) into one folder on your machine, then point Claude at it. Claude reads from it and writes the Voice of Customer brief back to it. If you run this every quarter, create a project from that folder so your sources, instructions, and memory stay attached.

Product / voc-q2
nps-verbatims-q2.csvApr 22, 2026412 KB
zendesk-export-feedback.csvApr 22, 20261.1 MB
sales-call-snippets.mdApr 20, 202638 KB
interview-01-ops-lead.docxApr 9, 202652 KB
interview-02 through 06.docxOptionalApr 20265 files
In Cowork’s chat bar:Product / voc-q2

The prompt

Copy this into Claude

Read this folder plus the #product-feedback Slack channel and the open Zendesk tickets tagged feedback. Cluster everything into 5 to 7 themes, count how often each shows up and how severe it is, pull the best verbatim for each, flag which map to a Linear roadmap item versus net-new, and write a one-page Voice of Customer brief for roadmap review.

Product / voc-q2

Why this works

Prompt

Give a number range. "5 to 7 themes" forces real clustering instead of a forty-row tag list, so the brief fits on one page and the roadmap conversation stays on the top signals.

Prompt

Ask for frequency and severity. Naming both gives Claude your ranking criteria, so the themes come back ordered by what matters to planning rather than just by how often they came up.

Prompt

Ask for the single best example. The single best quote does more in roadmap review than a wall of evidence; Claude picks the strongest line and links the rest underneath.

Source

Compare against your existing plan. "Map to a Linear roadmap item versus net-new" means the brief arrives already split into validate-what-we-planned and here-is-what-we-missed.

Get a better draft

Practice

Add an example to match. Drop an example you like into the folder and Claude matches your structure and voice.

Practice

Ask it to flag uncertainty. Add "flag anything you're not confident about" so you know where to look first when you review the draft.

Make Claude work for you

A plugin skill is a starting point. Customize it with your own practices and expertise, or save what you've done as a skill of your own. A few minutes of conversation and it runs with your standards from then on.

Make what we've done in this task so far into a skill, or edit the /synthesize-research skill with my feedback.

Product

Make it repeatable

Run it ahead of every roadmap review

Feedback piles up between planning cycles whether or not anyone is reading it. Ask Claude to set up a scheduled task, or open Scheduled in the sidebar, and the customized skill produces a fresh brief the Friday before each roadmap review.

Set up a scheduled task for every Friday at 4pm: run /synthesize-research against Product/voc-<current-quarter> plus the live Slack and Zendesk sources, and write the brief to that folder as voc-brief-<date>.md.

Product
Scheduled taskActive
Monthly Voice of Customer brief

Runs /synthesize-research against the quarter's VoC folder plus live Slack and Zendesk and writes the one-page brief back to the folder.

Every Friday at 4:00pmOpen in Claude

Share with your teammates

Your customized /synthesize-research now carries your severity scale, your standing sources, and your brief format. Share it so every PM on the team clusters feedback the same way, and roadmap review reads one consistent VoC page no matter whose area it covers.

Going forward