Loading

Generate project status reports

Pull status updates from your emails, Slack channels, meeting notes, and project tools to create a tracker that shows who's working on what, what's blocked, and where things stand—all in one place.

15 minClaude.ai

1. Describe the task

Status reporting often means sifting through your various tools and messages to find updates and decisions. Claude simplifies this by querying multiple data sources at once, extracting information from different formats, and creating organized reports. This turns hours of manual work into minutes.

Ask Claude to pull information from your connected tools and create a tracker that consolidates everything. The key is being specific about what you need tracked and where to look.

I need to consolidate project status from multiple sources into a task tracker.

Pull information from:

  • Gmail (past 2 weeks, search "Project Hermes")
  • Slack #hermes-sprint channel
  • Google Drive "Project Hermes" folder
  • Recent calendar meetings

For each task, I need to see:

  • Who owns it and what they're working on
  • Current status (not started, in progress, blocked, done)
  • Any blockers and how long they've been stuck
  • Notes from their updates about plans and challenges

Create an Excel tracker and include these features: visual status indicators, cell comments with context from sources (so I can hover and see the details), dropdown menus for status and priority (to make updates easy), and data bars showing progress visually.

The tracker should make it obvious at a glance where the problems are and who needs help.

2. Give Claude context

Enable connectors and integrations to give Claude direct access to your tools as live data sources, not just pasted snippets.

Required context

Once you’ve connected your Google Drive, Gmail, Google Calendar, and Slack tools, make sure they are toggled on in the chat bar settings.

Claude can then access your email threads, Drive file updates, calendar events, and Slack conversations to piece together what's actually happening with your project.

Google Drive
Connect
Browse all connectorsOpen in Claude

3. What Claude creates

Claude searches your connected tools, finds status updates from different sources, reconciles them into a single view, and creates an Excel tracker with visual indicators and context in cell comments.

I've searched your connected tools for Project Hermes updates and created a consolidated tracker.

Found across your tools:

  • 147 Gmail messages mentioning Project Hermes
  • 312 Slack messages in #hermes-sprint
  • 23 documents in Google Drive /Project Hermes folder
  • 18 calendar meetings with "Hermes" in the title

Key insights from consolidation:

  • Sarah said "80% done" in Slack but mentioned complexity in her 1-on-1 notes, so I adjusted to 45% in the tracker
  • Mike's been blocked on API spec for 4 days (mentioned in Slack Nov 1, still blocked Nov 4)
  • Lisa's approval escalated to VP Engineering (email thread shows 3 escalation attempts)
  • Team consensus from standup: data migration is highest risk item
  • I’ve created a spreadsheet file with 25 tasks, visual indicators, and cell comments with context from all sources.

4. Follow up prompts

Continue the conversation with Claude to refine, expand, or explore further.

Deep dive blockers

Pull all related conversations about a blocker to understand the full context.

The tracker shows Lisa's been blocked on approval for 4 days. Find every mention of this blocker across Slack, email, and meeting notes. I need to see the complete escalation history and current status.

Create weekly status report

Generate an executive summary from the tracker data.

Using the task tracker data, create a one-page status report for leadership. Include: overall progress percentage, number of blockers, which workstreams are at risk, and top 3 items that need executive attention.

5. Tricks, tips, and troubleshooting

Create a Skill for recurring reports

Create a custom skill for generating status reports to embed all the steps involved in the process. Once created, you can use the skill anywhere in Claude by referencing its name or description. This triggers Claude to run the workflow automatically.

Specify how to handle missing information

If Claude can't find certain information—maybe there's no Slack discussion or Drive files haven't been updated—it's better to say "no progress documented" than to have gaps silently smoothed over. In your prompt, you can specify: "If you don't find information for a work stream, note that explicitly rather than omitting it."

Add visual polish

Claude can opt for certain default fonts, colors, and styles. For differentiated outputs, you can request changes: "Choose a color scheme that's unique and aesthetically beautiful—avoid standard blues and grays," or "Select typography that feels modern and confident, not generic corporate." Specificity drives better design.

6. Ready to try for yourself?

Work with Claude to consolidate information between your project tools so you can focus on making decisions instead of copy and pasting into documents.