Loading

Genomic data analysis

With Claude as your research partner, analyze gene expression data to identify patterns and form testable hypotheses about biological mechanisms, while Claude handles the computational heavy lifting of bioinformatics and literature synthesis.

10 minClaude
Loading

1. Describe the task

Claude's ability to process large datasets and search scientific literature, combined with your domain expertise, lets you move from raw data to validated hypotheses in a fraction of the time it would take manually.

Share your genomic data with Claude and describe what you want to explore. Claude can analyze differential expression patterns, create visualizations, and search scientific databases to contextualize your findings.

My colleagues recently published the attached single-cell dataset that describes gene expression differences between adult and pediatric liver samples with a focus on the immune system. I would like to explore these samples but focus on the parenchymal cells and differences between adult and pediatric liver. Can you help me first go through the differentially expressed genes and create a heatmap and then also identify pathways or sets of genes that are enriched in each sample?

2. Give Claude context

To help Claude analyze your genomic data effectively, you'll need to provide your datasets and optionally connect to research databases.

Required context

Upload CSV or TSV files containing differential expression results, normalized counts, or other quantitative genomics data. Click the (+) button in the chat bar to browse through your files, or alternatively, drag and drop files into the chat box area.

Use connectors to give Claude access to research databases. You can browse through a variety of tools from trusted partners, built for Model Context Protocol, or add custom ones. Keep in mind, some connectors are only available using Claude for Desktop.

Claude can then use your genomic data files to perform computational analysis and generate visualizations.

Differential expression data filesCSV

3. What Claude creates

Claude examines your datasets, performs pathway enrichment analysis, creates visual representations of gene expression patterns, and identifies key biological processes enriched in each condition.

I'd be happy to help you analyze these differentially expressed genes between adult and pediatric liver parenchymal cells! Let me start by examining the datasets you've uploaded.

Perfect! I can see we have two datasets:

Pediatric-enriched genes: 2000 genes with positive log fold changes
Adult-enriched genes: 818 genes with positive log fold changes

Now let me create a comprehensive analysis including:

  1. A heatmap visualization of top differentially expressed genes
  2. Pathway enrichment analysis for both conditions

Excellent! I've completed a comprehensive analysis of the differentially expressed genes between adult and pediatric liver parenchymal cells. Here's what I found:

Key Findings:

Dataset Overview:

  • Pediatric-enriched: 1,999 genes with significantly higher expression
  • Adult-enriched: 817 genes with significantly higher expression

Top Pediatric-Enriched Genes:

The most striking pediatric markers show extremely high fold changes (8-25 log2FC):

  • KCNA5 (voltage-gated potassium channel) - 24.9 log2FC
  • HSPB7 (heat shock protein) - 24.7 log2FC
  • MYOZ1 (muscle development) - 24.3 log2FC
  • HAPLN2 (ECM proteoglycan) - 8.7 log2FC
  • CASQ2 (cardiac calcium sequestration) - 8.1 log2FC

Top Adult-Enriched Genes:

Adult liver shows moderate enrichment (3.6-5.3 log2FC) in mature metabolic functions:

  • APOA4 (lipid metabolism) - 5.3 log2FC
  • CYP2A7 (drug metabolism) - 4.6 log2FC
  • CHI3L1 (inflammatory marker) - 4.4 log2FC
  • F9 (coagulation factor IX) - 4.1 log2FC
  • CYP3A4 (primary drug metabolizing enzyme) - 3.6 log2FC

Pathway Enrichment Analysis:

Strongly Pediatric-Biased (>75%):

  • Cardiac/Smooth Muscle (89% pediatric) - developmental contractile machinery
  • Muscle/Contractile proteins (86%) - cytoskeletal maturation
  • Extracellular Matrix (85%) - tissue remodeling
  • Chemokines/Cytokines (81%) - immune recruitment
  • Heat Shock Proteins (80%) - stress response/development
  • Coagulation/Blood (78%) - hemostasis development

Adult-Biased (>60%):

  • CYP450/Drug Metabolism (87% adult) - mature xenobiotic processing
  • Secreted Proteins (83%) - hepatic synthetic function
  • Lipid Metabolism (80%) - mature lipid homeostasis
  • Glucose Metabolism (67%) - gluconeogenesis capacity
  • Ion Channels/Transport (65%) - mature hepatocyte function

Biological Insights:

Pediatric liver is characterized by:

  • Strong developmental programs (muscle, ECM, contractile proteins)
  • Active tissue remodeling and growth
  • Elevated stress response (HSPs)
  • Immune system recruitment signatures
  • Immature metabolic capacity

Adult liver demonstrates:

  • Mature metabolic specialization (CYP450s, lipid/glucose metabolism)
  • Established synthetic functions (coagulation factors, complement)
  • Reduced developmental signaling
  • Functional hepatocyte differentiation

Files Generated:

  • View heatmap - Top 50 genes from each group
  • View pathway analysis - Pathway enrichment comparison
  • View detailed summary - Gene statistics
  • View full pathway analysis - Complete pathway details
  • View pathway summary table - Summary statistics

4. Follow up prompts

Continue the conversation with Claude to refine, expand, or explore further.

Literature validation

Claude can search PubMed to distinguish which of your findings are well-documented in literature versus novel discoveries, helping you identify the most promising avenues for further research.

I'd like to focus on the extracellular matrix and its remodeling or function in the pediatric liver. I want to understand what is expected in these findings vs. what is new. Can you look at the ECM and remodeling proteins and explore the literature in PubMed to clarify citations of well-understood matrix proteins in the pediatric liver v. ECM components that do not currently have known functions in developmental or pediatric liver?

5. Tricks, tips, and troubleshooting

Connect PubMed for real-time literature integration

When Claude is connected to PubMed, it can access actual papers, extract specific experimental details, and find citations you might miss. This turns literature review from a multi-day task into a conversation. Claude provides reference links to all the articles it mentions, including identifying specific sections that you can deep dive on your own for further review.

Build your analysis incrementally

Start with exploratory data analysis and visualization, review the patterns, then dive deeper into specific pathways. This checkpoint approach lets you steer the analysis toward the most interesting findings rather than trying to do everything at once.

Ask Claude to show its computational methods

Request "show me the code" or "explain your analytical approach" to verify Claude is using appropriate statistical methods for your data type. This builds confidence in results and helps you explain your analysis to reviewers.

Continue working in your files

The files Claude creates are fully editable. Download the heat maps, pathway comparisons, and summary documents to continue working in your preferred tools.

6. Ready to try for yourself?

Whether you're exploring differential expression, validating findings against literature, or designing follow-up experiments, Claude can handle the computational heavy lifting while you focus on the creative work of scientific discovery.