Loading

Reconcile headcount

HRIS, the budget, and the GL agreeing on who's on the books.

10 minFinanceClaude Cowork
Loading

Set up

Connect your tools

Claude is more powerful when it works directly with your systems. You control permissions and access. Learn about tool access.

Add a connector for each tool you want Claude to use.

Gusto
Pull the active roster by cost center, employment type, and start date.
Connect
NetSuite
Read payroll postings to the GL by cost center for the period.
Connect
Google DriveOptional
Read the approved headcount plan from the FP&A planning folder.
Connect

Set your working folder

Drag the files you'll use (the Workday export, the headcount plan, the payroll register) into one folder and give Claude access to it in the Claude desktop app. Claude reads from the folder and writes the reconciliation back to it. Create a project from your headcount folder so the cost-center map and FTE-vs-contractor rules stay attached every month.

FY26-Close / Headcount / March
workday-roster-2026-03-31.xlsxApr 1, 2026410 KB
FY26-headcount-plan-v4.xlsxFeb 11, 202688 KB
payroll-register-mar.xlsxApr 2, 2026620 KB
cost-center-map.csvJan 5, 20266 KB
In Cowork’s chat bar:FY26-Close / Headcount / March

The prompt

Copy this into Claude

Reconcile March headcount across the Workday roster, the FY26 plan, and payroll in the GL. Match by cost center and employee ID, list every difference (unplanned hires, budgeted heads still open, roster entries with no payroll, contractors miscoded as FTE), and write the reconciliation by cost center to the close folder.

FY26-Close / Headcount / March

Why this works

Prompt

Say how to match the records. Naming HRIS, plan, and GL with "by cost center and employee ID" tells Claude exactly how the three tables join.

Prompt

List the categories you want. Hired-not-planned, open reqs, ghost roster, miscoded contractors are the four answers your business partners need; the recon comes back already tagged.

Prompt

Organize output for the reader. The output rolls up the way budget owners are accountable, so it's ready to forward.

Source

Put reference files in the folder. Your cost-center crosswalk handles the cases where HRIS and the GL use different codes.

Get a better draft

Practice

Ask for cost impact. "Show the loaded-cost impact of each break" turns a count into a number leadership reacts to.

Practice

Ask what changed. Add "compare to last month's recon and highlight new breaks" so you're chasing only what moved.

Make Claude work for you

Tell Claude your own rules for this task, such as your break categories and your loaded-cost assumptions, then save what you've done as a skill of your own. A few minutes of conversation and it runs with your standards from then on.

Make what we've done in this task so far into a skill called /headcount-recon.

FY26-Close / Headcount

Review the skill, and save it if Claude hasn't already.

Make it repeatable

Run it on a schedule

Headcount ties on the same day every close. Ask Claude to set up a scheduled task, or open Scheduled in the sidebar, and /headcount-recon runs against the newest roster and payroll automatically.

Set up a scheduled task for every Monday at 9am: if a new Workday export is in FY26-Close/Headcount, run /headcount-recon on that export, the FY26 plan, and the payroll register, and write the by-cost-center recon there.

FY26-Close / Headcount
Scheduled taskActive
Headcount reconciliation

Runs /headcount-recon to tie the Workday roster, the FY26 plan, and the payroll register by cost center and writes the categorized break list to the close folder.

Every Monday at 9:00amOpen in Claude

To use a folder on your computer during a scheduled task, keep your computer on and awake with the Claude desktop app open so Claude can access it.

Share with your teammates

Your /headcount-recon skill now carries your cost-center map, your break categories, and your loaded-cost assumptions. Share it so HR, FP&A, and Accounting all reconcile from the same definition of a head.

What changes for the headcount review