Loading

Draft the incident postmortem

Timeline, root cause, and action items from the incident channel.

10 minEngineeringClaude Cowork
Loading

Set up

Try a plugin

The Engineering plugin ships with /incident-response and other incident-and-ops skills as a starting point, already structured to walk an incident channel and reconstruct a timeline. If your admin manages plugins and it's not available yet, skip this step. The prompt below works without it.

EngineeringStreamline engineering workflows — standups, code review, architecture decisions, incident response, and technical documentation. Works with your existing tools or standalone.
Add
/incident-responseRun an incident response workflow — triage, communicate, and write postmortem.
Open in Claude
/standupGenerate a standup update from recent activity.
Open in Claude

Connect your tools

Claude is more powerful when it works directly with your systems. You control permissions and access. Learn about tool access.

Add a connector for each tool you want Claude to use.

Slack
Read the incident channel end to end and pull every timestamp, decision, and status update.
Connect
PagerDuty
Pull the alert timeline, who was paged, and when the incident was acknowledged and resolved.
Connect
DatadogOptional
Attach the error-rate and latency graphs for the impact window.
Connect

Set your working folder

Drag the files you'll use (your postmortem template, the runbook, any log exports or graph screenshots) into one folder and point Claude at it. Claude reads the template from there and writes the draft, the timeline, and the action-item tracker back to it. Create a project from your incidents folder so your template, severity definitions, and blameless-language guide stay attached.

Incidents / 2026-04-22-checkout-5xx
postmortem-template.mdJan 9, 20263 KB
checkout-service-logs.txtApr 22, 20261.4 MB
error-rate-graph.pngApr 22, 202688 KB
In Cowork’s chat bar:Incidents / 2026-04-22-checkout-5xx

The prompt

Copy this into Claude

From #inc-2026-04-22-checkout-5xx, reconstruct the sequence of events with timestamps, write the customer impact summary, identify the root cause and contributing factors, and draft the postmortem in our template with owners on every action item. Be blameless: describe what the system did, not who made a mistake.

Incidents / 2026-04-22-checkout-5xx

Why this works

Prompt

Reconstruct, don't summarize. Asking for the timestamped sequence means the timeline is built from evidence, not memory.

Prompt

Separate root cause from contributing factors. Forces a real causal chain instead of a single scapegoat line.

Prompt

State the tone you want. Language stays on system behavior; the doc survives review.

Source

Provide your template as context. Output drops straight into your sections, your severity scale, your action-item format.

Get a better draft

Practice

Add an example to match. Drop an example you like into the folder and Claude matches your structure and voice.

Practice

Ask it to flag uncertainty. Add "flag anything you're not confident about" so you know where to look first when you review the draft.

Make Claude work for you

A plugin skill is a starting point. Customize it with your own practices and expertise, or save what you've done as a skill of your own. A few minutes of conversation and it runs with your standards from then on.

Make what we've done in this task so far into a skill, or edit the /incident-response skill with my feedback.

Incidents

Make it repeatable

Run it when the incident closes

The draft should exist before the review meeting is scheduled. Ask Claude to set up a scheduled task, or open Scheduled in the sidebar, and the customized skill watches for resolved incidents and writes the first draft into the matching folder.

Set up a scheduled task for every weekday at 6pm: check PagerDuty for incidents resolved in the last 24 hours, run /incident-response on each one, and write the draft to Incidents/<incident-id>/incident-response-draft.md.

Incidents
Scheduled taskActive
Postmortem first draft

Daily at 6pm, finds incidents resolved in the last 24h, runs /incident-response against the channel and timeline, and writes the draft to the incident folder.

Every weekdays at 6:00pmOpen in Claude

Share with your teammates

Your customized /incident-response now carries your template, your severity definitions, and your blameless-language rules. Share it so every on-call engineer writes the doc the same way, and the review meeting starts at "is this right" instead of "who's writing this up."

What changes for incident review