Loading

Interview debrief synthesis

Where the panel agreed, where they split, what to resolve.

10 minHRClaude Cowork
Loading

1. Set up

Try a plugin

The Human Resources plugin ships with /recruiting-pipeline and other recruiting skills as a starting point, already structured to compare scorecards against a rubric and surface agreement and splits. If your admin manages plugins and it's not available yet, skip this step. The prompt below works without it.

Human ResourcesStreamline people operations — recruiting, onboarding, performance reviews, compensation analysis, and policy guidance. Maintain compliance and keep your team running smoothly.
Add
/recruiting-pipelineTrack and manage recruiting pipeline stages.

Connect your tools

Claude Cowork is more powerful when it works directly with your systems. You control permissions and access. Learn about tool access.

Navigate to Customize → Connectors in Cowork to set up.

Set your working folder

Drag the files you'll use (the scorecard export or pasted feedback, the role's competency rubric, the interview plan) into one folder on your machine, then point Cowork at it. Cowork reads from it and writes the debrief brief back to it. If you run debriefs every week, create a Cowork project from the role folder so the rubric and instructions stay attached.

Hiring / Senior-PM-Growth / debrief
scorecards-export-ARivera.csvApr 21, 202628 KB
competency-rubric.pdfFeb 10, 2026142 KB
interview-plan.docxFeb 10, 202636 KB
In Cowork’s chat bar:Hiring / Senior-PM-Growth / debrief

2. The prompt

Copy this into Claude Cowork

Synthesize the interviewer scorecards into the debrief brief: where the panel converged, where they split, which signals are strong versus anecdotal, which competencies weren't covered, and the three questions to resolve in the debrief. Do not recommend hire or no-hire; that decision belongs to the panel.

Hiring / Senior-PM-Growth / debrief

Why this works

Prompt

State what not to do. "Do not recommend hire or no-hire" is in the prompt because Claude does not make hiring decisions; the brief organizes the evidence so the people in the room can.

Prompt

Ask it to weigh the evidence. Asking which signals are "strong versus anecdotal" forces the brief to weight a pattern across four scorecards differently from one interviewer's aside.

Prompt

Ask for what's missing. "Which competencies weren't covered" checks the scorecards against the rubric in the folder so the panel knows where it's deciding without evidence.

Source

Include your criteria with the data. The scorecards, the competency rubric, and the interview plan sit in the working folder, so convergence and gaps are measured against the bar you set for this role.

Get a better draft

Practice

Add an example to match. Drop an example you like into the folder and Cowork matches your structure and voice.

Practice

Ask it to flag uncertainty. Add "flag anything you're not confident about" so you know where to look first when you review the draft.

3. Make Cowork work for you

A plugin skill is a starting point. Customize it with your own practices and expertise, or save what you've done as a skill of your own. A few minutes of conversation and it runs with your standards from then on.

Make what we've done in this task so far into a skill, or edit the /recruiting-pipeline skill with my feedback.

Hiring

4. Make it repeatable

Run it when the last scorecard is in

The brief should be waiting before the debrief starts. Type /schedule in the prompt, or open Scheduled in the Cowork sidebar, and the customized skill runs every weekday morning. Cowork checks the hiring folder for candidates with all scorecards submitted and runs /recruiting-pipeline on each.

/schedule Weekdays at 9am. Check the hiring folder for candidates with all scorecards in, run /recruiting-pipeline on each, and write the brief to Hiring/<role>/debrief.

Hiring
Scheduled taskActive
Debrief brief on scorecard complete

Runs /recruiting-pipeline each weekday morning on any candidate with all scorecards in the hiring folder and writes the brief to that role's debrief folder.

Every Weekdays at 9am · checks the hiring folder for complete scorecard setsOpen in Cowork

5. Share with your teammates

Your customized /recruiting-pipeline now carries your rubric, your convergence threshold, and the rule that the decision stays with humans. Share it so every hiring manager and recruiter walks into debrief with the same brief, and the panel spends its time on the open questions instead of re-reading scorecards.

Going forward