Loading

Legal research

A structured memo with citations, not a list of links.

10 minLegalClaude Cowork
Loading

Set up

Try a plugin

The Litigation Legal plugin is the starting point: its drafting skills, like /brief-section-drafter, tag every citation with the research source it came from and flag anything drawn from model knowledge alone as [verify], so you know what to confirm before anyone relies on the memo. Later on this page you'll save the way you run this memo as your own /research-memo skill. It's one of twelve practice-area plugins for legal teams. If your admin manages plugins and it's not available yet, skip this step. The prompt below works without it.

Litigation LegalManages the litigation portfolio — matters, deadlines, holds, demands, outside counsel — and does the work: claim charts (patent and civil), chronologies, depo prep, privilege logs, brief drafting. Adapts to how you work litigation: in-house, firm, or solo.
Add
/brief-section-drafterDraft a brief section in house style, consistent with the case theory — every fact cited, every case checked, every argument tied to the theory.
Open in Claude
/chronologyBuild or update a chronology from declared document sources and uploads — dated events extracted, de-duped, and tagged by significance per the matter theory.
Open in Claude
/cold-start-interviewHouse cold-start for the litigation plugin — branches by role (in-house, firm associate, solo) and side (plaintiff, defense, both), captures risk calibration, landscape, and house style, and writes the practice profile.
Open in Claude

Connect your tools

Claude is more powerful when it works directly with your systems. You control permissions and access. Learn about tool access.

Add a connector for each tool you want Claude to use.

CoCounsel Legal (Thomson Reuters)
Surface relevant case law and regulatory guidance from authoritative content so every citation is verifiable.
Connect
Microsoft 365
The memo lands as a Word doc in your house format and saves to SharePoint, not a chat reply you reformat.
Connect
iManage
Pull prior memos on the same question from the matter workspace so the answer builds on what the team already knows.
Connect

Set the working folder

Put the research request, the relevant facts, and a prior memo in your house format in one folder on your machine, then in the Claude desktop app click + Add folder and select it. Save it as a project so your memo format, instructions, and memory stay attached for the next question — Claude reads from the folder and writes the memo back to it.

Research / Acme-Indemnification-Q
research-request-and-facts.docxMay 12, 202624 KB
memo-template-house-format.docxJan 8, 202638 KB
In Cowork’s chat bar:Research / Acme-Indemnification-Q

The prompt

Copy this into Claude

Research this question. Surface the relevant case law and regulatory guidance via Thomson Reuters and draft a research memo: question presented, short answer, the discussion grouped by authority, and a list of open issues. Cite every proposition to the source you relied on.

Research / Acme-Indemnification-Q

Why this works

Prompt

Name the source. "Via Thomson Reuters" routes the search to authoritative content, so the citations are verifiable instead of plausible.

Prompt

Dictate the structure. Question presented, short answer, discussion, open issues is the format your readers expect, so the draft is editable rather than rewritable.

Prompt

Require a citation for every proposition. Forces the memo to show its work, and you can spot the unsupported sentence at a glance.

Source

Let the working folder supply the facts. The request and the relevant facts sit in the folder, so the memo applies the law to your situation rather than restating it in the abstract.

Get a better draft

Practice

Add an example to match. Drop a memo you like into the folder and Claude matches your structure, citation style, and voice.

Practice

Ask it to flag uncertainty. Add "flag anything you're not confident about" so you know where to look first when you review the draft.

Make Claude work for you

The plugin is a starting point — save the way you just ran this memo as a skill of your own, with your practices and expertise built in. A few minutes of conversation and it runs with your standards from then on.

Make what we've done in this task so far into a skill called /research-memo, with my house format, citation style, and jurisdictions built in.

Research

Make it repeatable

Run it on every new question

A research request lands in the intake folder, the cited first draft should already be writing. Ask Claude to set up a scheduled task, or open Scheduled in the sidebar, and the customized skill runs whenever a new request is added.

Set up a scheduled task for weekdays at 9am: check Research/Intake for new requests and run /research-memo on each one, saving the memo to a subfolder named for the question.

Research
Scheduled taskActive
First-draft research memo

Runs /research-memo on every new request in Research/Intake and saves the cited memo to a subfolder named for the question.

Every weekday at 9amOpen in Claude

Share with your teammates

Your /research-memo skill now carries your house format, your citation style, and your jurisdictions. Share it so every memo the team produces reads the same way, and the requester gets a consistent first draft no matter who picks it up.

Going forward