Loading

Log sales calls to your CRM

Claude in Chrome can read your calendar, match attendees to Salesforce contacts, and draft activity logs for each call. You add notes and approve before anything gets created.

10 minSalesClaude in Chrome
Log sales calls to your CRM result

1. Describe the task

Claude reads your Google Calendar, finds each meeting's attendees in Salesforce, and drafts activity logs. You provide notes on what was discussed and review everything before Claude creates the records.

This works for logging a single day or catching up on a backlog. Claude handles the cross-referencing and formatting; you add the context that makes the logs useful.

Log my calls from today in Salesforce.

Steps:

  1. Go to my Google Calendar and find today's external meetings (skip internal)
  2. For each meeting, look up the attendees in Salesforce
  3. Create an activity log for each call—I'll provide a quick summary of what was discussed
  4. Format each log with next steps included

Do not submit. Show me everything for review before saving to Salesforce.

2. Give Claude context

Claude uses browser use to work across your calendar and CRM through your existing browser sessions. If you're logged into Google Calendar and Salesforce, Claude can read your meetings, look up contacts, and create activity records. No API configuration or IT tickets required.

Required context

Log into Google Calendar and Salesforce in Chrome before starting. Claude navigates between them using your existing sessions.

3. What Claude creates

Claude shows what it found on your calendar, matches attendees to Salesforce contacts, and drafts activity logs for your review.

External Meetings Today

5 found — Here's the status:

9:00 AM — Intro call - Acme Corp
- Salesforce match: Sarah Chen (VP Ops)
- Status: Ready to log

10:30 AM — Demo - TechStart
- Salesforce match: Marcus Johnson
- Status: Ready to log

1:00 PM — Follow-up - Blue Sky
- Salesforce match: Rachel Torres
- Status: Ready to log

2:30 PM — Pricing - Orion Systems
- Salesforce match: James Park
- Status: Ready to log

4:00 PM — Discovery - NewCo
- Salesforce match: No match found
- Status: Needs input

Ready to Log (4 calls)

Give me a quick summary for each and I'll format the activity log.

1. Acme Corp — Sarah Chen

You: "Good discovery call. Evaluating us vs Competitor X. Pain point is reporting—current tool takes 2 hours for what should take 5 minutes. Decision by end of Q1. Next step is technical demo with ops team."

Draft Activity Log:
- Subject: Discovery Call - Acme Corp
- Type: Call
- Related To: Acme Corp - New Business

Description:

Discovery call with Sarah Chen (VP Operations).

Discussion:
- Evaluating our solution against Competitor X
- Primary pain point: reporting inefficiency (2 hours for reports that should take 5 minutes)
- Decision timeline: End of Q1

Next Steps:
- Schedule technical demo with operations team
- Send competitive comparison materials

Needs Your Input

5. NewCo Discovery

No contact found matching the attendee email (alex@newco.io).

Options:
- Create a new contact record
- Log the activity against the Account only
- Skip this one

Once you confirm and give me the remaining summaries, I'll show the complete batch for final review.

4. Follow up prompts

Continue the conversation with Claude to refine, expand, or explore further.

Update opportunity stages

While logging activities, update the opportunity records based on what you learned.

For Acme Corp, move the opportunity to "Demo Scheduled" and update the close date to end of Q1. Add Competitor X to the competitors field.

Catch up on the week

Process multiple days of calls at once before a pipeline review.

I've fallen behind on logging. Can you do this for all my external meetings from the past week? I'll review everything before our Monday pipeline meeting.

Create missing contacts

Add new contacts when attendees don't exist in Salesforce yet. Claude can create them and link the activity in one step.

Go ahead and create a contact for Alex at NewCo. His title is Director of Partnerships—you can pull the rest from his email signature in the calendar invite. Then log the activity against that new record.

5. Tricks, tips, and troubleshooting

Drag Calendar and Salesforce into the same tab group

For cross-app workflows, drag both Google Calendar and Salesforce into Claude's tab group. You'll see a tab group highlighting the tabs Claude can access. Now Claude can read calendar attendees and look up Salesforce contacts simultaneously—no tab switching. Before visiting new sites, Claude asks for permission. You can grant site-level permissions for websites you trust, allowing Claude to work without repeated approvals on those specific domains.

Permissions before taking actions

Before clicking "send," "publish," "post," "submit," or similar action buttons, Claude asks for approval. This includes sending emails, posting to social media, submitting forms, or messaging others on your behalf.

Save your workflow as a shortcut

Once you have an activity log format that works, save the prompt as a shortcut by clicking on the shortcut icon below a successful prompt. You can also set a schedule for when you want the workflow to run next. Alternatively, manually trigger the workflow, by typing "/" and selecting the shortcut.

6. Ready to try for yourself?

Claude in Chrome is available to all paid plan users. Install the extension, log into Google Calendar and Salesforce, and ask Claude to log today's calls. It works with your existing browser sessions—no integrations to configure.

Try in Claude