Loading

Map your lit review mid-conversation to surface the underlying debate

Claude reads your stack of papers and draws the argument structure inline — clusters by claim, tension lines where camps disagree, blind spots per group. A reading of the debate you test against your own, as you work through the set.

15 minResearchClaude
Loading

1. Describe the task

You've read the papers. Each made sense on its own. What gets hard around paper twelve is holding the shape of the whole thing — which papers are building on each other, which are in tension, what each camp is taking for granted. Claude can draw that shape inline as you work through the set: clusters by claim, tension lines where camps disagree, a panel per cluster on what it's missing. The map is one reading of the debate — something to check against your own sense of where the papers sit. Where you'd cluster differently is often where your own argument starts taking shape.

Here a grad student has read twenty papers on AI in K-12 and lost the thread. Claude draws five argument clusters with tension lines between them, and the blind-spot panels give the student something to check against their own sense of the literature.

I've read 20 papers on AI in K-12 and I've lost the thread. Can you map out who's actually agreeing with who and where the real disagreements are? I can't tell anymore which papers are building on each other and which are talking past each other. If I click into a group, give me the short version of what they've got and what they're missing.

2. Give Claude context

Attach the papers or notes. The more of each paper Claude can see — abstract, claims, who's cited — the more the map reflects what's there rather than a generic reading.

Required context

Papers or a consolidated notes file.

Paper notesPDF

3. What Claude creates

Claude clusters by argument — so the map is a picture of the debate, not a keyword tree. The blind-spot section in each cluster panel is Claude's reading of what that camp consistently undertheorizes, which is the kind of thing you stop seeing once you're inside a literature. The map is a position you check: where it matches your sense of the field, you've confirmed something; where it doesn't, you've found either a place you're wrong or the beginning of your own reading.

Claude's response with an argument map of the literature: five clusters — AI literacy, AI-powered pedagogy, Student agency, Assessment & analytics, and Critical & equity — connected by tension lines, with an expanded panel for AI-powered pedagogy listing its core claim, key voices, what they agree on, and blind spots

4. Follow up prompts

Continue the conversation with Claude to refine, expand, or explore further.

Click an element in the map to go deeper

Click any element in the map and Claude expands it below — the map stays, the detail opens beneath. Here, a tension line surfaces which papers are in it.

Walk me through the assessment-vs-surveillance tension — which specific claims does the critical camp push back on, and do the analytics papers engage or talk past it?

Ask Claude to write up what the map showed

Claude writes the lit review section using the map as the outline — one paragraph per cluster, one per tension line — and you edit from there.

Draft the "state of the debate" section for my lit review from this map. One paragraph per cluster, then one per tension line.

Tell Claude where you'd draw it differently and it redraws

Tell Claude where you'd draw a boundary differently and it redraws — your correction reshapes the map.

I think the Williamson paper belongs between the analytics and critical camps, not inside analytics. Redraw with it as a bridge and show me what changes about the tension lines.

5. Tricks, tips, and troubleshooting

How you word your prompt shapes what you get

"Who's agreeing with who and where the disagreements are" asks Claude to cluster by argument — that's what gets tension lines. A plain "organize these papers" tends to produce a topic tree; this phrasing produces a map of the debate. Papers on the same subject can sit in opposite camps, and that's what you want to see.

Check the visual against your own understanding

The clusters are Claude's interpretation. If a paper you'd call a bridge ended up firmly in one camp, say so and watch the map adjust. Where you disagree is worth paying attention to — either Claude's read is sharper than yours, or yours is sharper than Claude's, and the second case is an insight you can write up.

What to do with the visual next

Ask Claude to turn the map into an artifact to keep it live: add a paper next week and redraw without re-uploading the rest. Or ask Claude to write the "state of the debate" section from the clusters. The map is an outline you've tested; the paragraphs come from what it shows.

6. Ready to try for yourself?

Try it on the literature that's stopped making sense as a whole — attach what you have and ask Claude to map the camps. Hover over the map for options to copy an image, or ask Claude to turn the map into an artifact if you want to keep iterating on it across the review.