Loading

Map your understanding and build lessons from the gaps

Claude Opus 5.5 traces your confusion to its source. It maps what you already understand, finds the specific misconception underneath, and builds personalized learning experiences around it.

20 minPersonalClaude

1. Describe the task

Opus 5.5 maps what you already understand before trying to explain anything. It asks diagnostic questions, finds the specific point where your reasoning breaks, and builds the explanation from that gap.

From a single conversation, it produces three artifacts: an interactive lesson built around your misconception, a workbook that applies the concept to your own data, and a concept map connecting forward. Describe the concept you're stuck on and what you do understand. The prompt below does three things worth copying: it pins down the exact step where understanding breaks, it says what a good explanation would let you do afterward, and it attaches the data the workbook will be built from.

I keep running into “Bayesian reasoning” in things I read—essays, podcasts, even conversations at work. People say “update your priors” or “you’re ignoring the base rate” and I nod along, but I can’t actually follow the logic when it gets specific. I understand basic probability fine. I can calculate odds, I know what a conditional probability is in the abstract. But when someone explains why a 99% accurate test doesn’t mean a 99% chance you’re sick, I lose the thread halfway through.

Help me understand this. A good explanation is one I could redo with different numbers on my own, so check my reasoning as we go and I’ll tell you what lands and what doesn’t. Then build me an interactive lesson, a workbook I can use to audit which signals in my hiring pipeline actually predict success, and a concept map connecting it to what I’ll encounter next. I’ve attached our hiring pipeline export, applications through 12-month retention, so you can work from our real numbers.

2. Give Claude context

The diagnostic works from conversation alone. Files come in only when you want the workbook built from your own numbers.

Required context

  • No files needed for the diagnostic itself. If you want a personalized workbook, attach a CSV or XLSX export of your data, the way the example prompt attaches a hiring pipeline export that runs from applications through 12-month retention. Opus 5.5 scans across the full dataset and builds the analysis around your actual figures.

Optional context

  • Your screening or pipeline data: CSV or XLSX with candidate records, interview scores, hiring decisions, and outcomes, or any data where you're using a signal to screen or sort a population
  • Extended Thinking gives Opus 5.5 space to think step by step before responding. For a task like this, where Claude needs to reason carefully about your knowledge structure to find a hidden misconception, that extra reasoning depth makes the diagnostic more precise. You can see Claude's thinking process as it works through the problem.

3. What Claude creates

Claude asks diagnostic questions first, probing what you know until it identifies the specific misconception. Then it rebuilds from the gap and produces all three artifacts. Opus 5.5 stays persistent through this entire sequence, and its writing keeps pace: the explanation, lesson, workbook, and concept map all maintain a consistent voice calibrated to your actual comprehension level.

Let me figure out where your understanding is solid and where it breaks.

You said you understand basic probability and conditional probability in the abstract. Quick scenario: a disease affects 1 in 1,000 people. A test is 99% accurate. You test positive. What's the probability you actually have the disease?

[After your response]

You said about 99%. That's the exact misconception I was looking for.

The answer is about 9%. Imagine testing 1,000 people. One has the disease, and the test catches them. But of the 999 healthy people, 1% get false positives. That's about 10 people. So you have 11 positive results, and only 1 is actually sick.

The core confusion: people treat the accuracy of a signal as the probability of the conclusion, without asking how common the thing they're looking for is. A hiring manager sees that 90% of successful hires had a certain trait, so they screen for it. But if 90% of all candidates have that trait, it predicts nothing.

Now let me build you three things you can keep.

Interactive lesson: Base rate explorer

[View the interactive lesson]

A simulator where you adjust base rates, test accuracy, and specificity across domains and watch how the ratio of true positives to false positives shifts in real time.

Signal audit workbook: your hiring pipeline

Since you uploaded your spreadsheet, I pulled your team's hiring data directly. Three tabs: your pipeline with base rates at each stage, a signal audit showing which interview criteria actually predict success (your technical assessment moves the needle from 8% to 34%; your culture fit score barely moves it), and a decision framework for evaluating any screening criterion.

[Download: signal-audit-workbook.xlsx]

Concept map: how Bayesian reasoning connects forward

A one-page visual connecting base rate reasoning to signal detection theory, the prosecutor's fallacy, information gain, and why A/B tests need control groups. Each concept links to the reasoning chain that explains it.

[View the concept map]

4. Follow up prompts

Each follow-up below builds on something the first conversation produced: the signal audit, the workbook, and the concept map.

Test it against your own data

The workbook gives you the baseline. Push on the signal you most want to believe. Opus 5.5 scans across large files and datasets before responding, so it handles messy real-world numbers without oversimplifying.

Walk me through which interview criteria actually predict success once you factor in the base rates. I especially want to know about our new case study exercise—we added it in Q3 and our hire quality seems better. Is the case study a real signal or are we seeing what we want to see?

Keep working in your spreadsheet

Open the workbook in Excel and continue the analysis with Claude in Excel. Claude works directly in a sidebar in Excel, where it can read your data, modify formulas, and build on the workbook without leaving your spreadsheet.

I downloaded the signal audit workbook. Can you add a tab that checks whether any of our interview signals are redundant—measuring the same thing as another signal we already screen for? I want to cut the ones that aren’t adding new information.

Build a longer learning sequence

Work through the concept map one piece at a time. Opus 5.5 carries instructions through longer conversations without drifting, so the diagnostic context holds as you move through related topics.

Now that I understand base rates, I want to build out my understanding of the related concepts on the map—signal detection theory, information gain, and the prosecutor's fallacy. Can you create a learning sequence that covers them one at a time, with a workbook exercise for each?

5. Tricks, tips, and troubleshooting

Front-load what you know

Opus 5.5 invests in understanding your knowledge structure before trying to change it. The more clearly you describe where your understanding is solid, the faster Claude can locate where it breaks. What you get out mostly reflects what you put in, so spend your effort describing your starting point rather than hunting for the perfect phrasing. “I understand basic probability but I can’t follow base rate arguments” is a sharper starting point than “I don’t understand statistics.” The gap between what clicks and what doesn’t is usually where the misconception lives.

Say it once

You don’t need to repeat your requirements or add “and remember to...” reminders. Opus 5.5 follows instructions precisely through the full diagnostic, the artifact construction, and any follow-ups. State what you want upfront and trust that it carries through.

Check the workbook against your own data

Before you change a screening step based on the signal audit, pick one figure from it, like the success rate behind your strongest signal, and recount it from the raw rows in your export. If your hand count matches, you can rely on the rest of the tab. If it doesn't, tell Claude which number is off and it rebuilds the calculation and shows its work.

6. Ready to try for yourself?

Describe a concept you're stuck on and what you do understand. Claude builds the explanation from there.