After a project or customer call, someone usually writes up the decisions and action items and copies them into the tracker.
With Claude Tag, connect the tracker to the project channel where your call recorder posts transcripts. Then give Claude Tag the job as a standing responsibility(opens in new tab). With proactive replies(opens in new tab) on for the channel, Claude picks up each transcript post that tags it, so no one on the team has to tag it, and posts the decisions and action items in its thread. It files the tickets and publishes the notes as a page(opens in new tab) there. From there, anyone in the thread can follow up to adjust Claude's output, like to correct an owner or date.
Set up
What to ask Claude, and what it does
Send this once in your project channel. From then on, each time the recorder posts a transcript, Claude reads it and replies in that post's thread. Ask Claude to file tickets only if its tracker connection in this channel can create them, and name the board if there is more than one.
The recorder posted the transcript below the following Wednesday, and nobody tagged Claude:
The recorder includes @Claude in each transcript post. With Respond automatically on, Claude replied without a person tagging it. The tickets are under Claude's name, and nothing was sent to the customer.
Before anyone starts on a ticket, read the action items against the transcript, and correct an owner or a date in the thread.
Follow ups
Correct an owner in the thread
Anyone in the thread can correct Claude with a plain reply, and Claude updates the ticket and the page to match (reply in the thread to steer(opens in new tab)). Sam, who was on the call, replies under the notes:
Ask for a decision doc instead
Claude writes whichever document you name from the same thread, so when a call settled one question, ask for a decision doc instead of notes (turn threads into docs(opens in new tab)).
File one more ticket from the thread
When someone in the thread raises a new task and names an owner, ask Claude to file it. Claude posts the ticket link in the thread.
Have Claude reply only when tagged
With Respond automatically off, Claude replies only when a person tags it, and posts from the recorder are ignored until someone in the channel turns it back on (quiet the whole channel(opens in new tab)).
Related resources
- Learn more in the Introduction to Claude Tag(opens in new tab) course.
- Get started with Claude Tag(opens in new tab): add @Claude to a channel and see what it can read there.
- Turn threads into docs and tickets(opens in new tab): the Claude Tag docs on documents, tickets and hosted pages from a thread.