Loading

Slack and Teams message sweep

A topic-grouped sweep of your important channels.

10 minClaude Cowork
Loading

Set up

Connect your tools

Claude is more powerful when it works directly with your systems. You control permissions and access. Learn about tool access.

Add a connector for each tool you want Claude to use.

Microsoft 365
Sweep Teams chats and Outlook threads so the daily roundup covers the Microsoft side too.
Connect

Set your working folder

This one runs almost entirely through connectors, so the working folder is light. Give Claude access to a notes folder in the Claude desktop app if you want each day's sweep saved as a file you can search later; otherwise the sweep stays in the chat. Claude can save drafts in Slack and Gmail. It can't save drafts in Teams, so those replies stay in the chat too. If you run the sweep daily, create a project so your channel list and reply preferences stay attached.

Notes / Inbox-Sweeps
sweep-2026-04-24.mdApr 24, 20263 KB
sweep-2026-04-23.mdApr 23, 20262 KB
In Cowork’s chat bar:Notes / Inbox-Sweeps

The prompt

Copy this into Claude

Sweep my unread Slack DMs and mentions, Teams activity feed, and Gmail inbox from the last 24 hours. Group everything by topic, not by app. For each topic, tell me whether it needs a reply from me, needs reading, or is just FYI. Draft a reply for everything in the first bucket and keep each to three sentences or fewer.

Notes / Inbox-Sweeps

Why this works

Prompt

Say how to group the results. The same conversation often spans a Slack thread, a Teams ping, and an email; "by topic, not by app" collapses them into one item so you reply once instead of three times.

Prompt

Sort by the action needed. Separating "needs a reply" from "needs me to read it" from "FYI" means the drafts only land where you'd actually type, and the rest is skimmable.

Prompt

Set a length limit. "Three sentences or fewer" keeps the replies in your voice for a quick edit-and-send rather than a paragraph you'd never write yourself.

Source

Let the connected tools supply context. Slack, Teams, and Gmail are read live through the connectors, so the sweep reflects what's actually sitting unread right now, not a stale export.

Get a better draft

Practice

Add an example to match. Drop an example you like into the folder and Claude matches your structure and voice.

Practice

Ask it to flag uncertainty. Add "flag anything you're not confident about" so you know where to look first when you review the draft.

Make Claude work for you

Tell Claude your own rules for this task, such as which channels to include and which messages to skip, then save what you've done as a skill of your own. A few minutes of conversation and it runs with your standards from then on.

Make what we've done in this task so far into a skill called /message-sweep.

Notes / Inbox-Sweeps

Review the skill, and save it if Claude hasn't already.

Make it repeatable

Run it every morning at 8am

The sweep should be waiting before you open Slack. Ask Claude to set up a scheduled task, or open Scheduled in the sidebar, and /message-sweep runs every weekday morning against your live connectors.

Set up a scheduled task: run /message-sweep every weekday at 8:00am against Slack, Teams, and Gmail, and post the topic-grouped sweep with drafts to me as a Slack DM.

Notes / Inbox-Sweeps
Scheduled taskActive
Morning message sweep

Runs /message-sweep across Slack, Teams, and Gmail and DMs you the topic-grouped list with reply drafts.

Every weekday at 8:00amOpen in Claude

Share with your teammates

Your /message-sweep skill now carries your channel list and your skip rules. Share it so teammates with the same channels get the same sorted morning, and new joiners inherit the watch-list on day one.

Going forward