Loading

Metrics deep-dive to narrative

What moved, why, and which ship caused it.

10 minProductClaude Cowork
Loading

Set up

Try a plugin

The Product Management plugin ships with /metrics-review and other analysis skills as a starting point, already structured to find the anomaly, segment to the driver, and write the story. If your admin manages plugins and it's not available yet, skip this step. The prompt below works without it.

Product ManagementWrite feature specs, plan roadmaps, and synthesize user research faster. Keep stakeholders updated and stay ahead of the competitive landscape.
Add
/metrics-reviewReview and analyze product metrics with trend analysis and actionable insights.
Open in Claude
/stakeholder-updateGenerate a stakeholder update tailored to audience and cadence.
Open in Claude

Connect your tools

Claude is more powerful when it works directly with your systems. You control permissions and access. Learn about tool access.

Add a connector for each tool you want Claude to use.

Amplitude
Connect
Databricks
Query the metrics tables directly so the narrative cites the same numbers as the dashboards.
Connect

Set your working folder

Drag the files you'll use (the Amplitude or Mixpanel CSV export, last week's narrative for comparison, the changelog if it's a flat file) into one folder on your machine, then point Claude at it. Claude reads from it and writes the narrative and chart images back to it. If you write this every week, create a project from that folder so your metric definitions, instructions, and memory stay attached.

Product / metrics / wk17
amplitude-activation-funnel-wk17.csvApr 24, 20262.4 MB
looker-retention-by-plan.csvApr 24, 2026880 KB
changelog-apr.mdApr 23, 20269 KB
narrative-wk16.mdOptionalApr 17, 20266 KB
In Cowork’s chat bar:Product / metrics / wk17

The prompt

Copy this into Claude

Find the anomaly in this week's activation funnel. Segment by plan, platform, and signup source until you've isolated the driver, check it against what shipped in the same window, and write the "what happened and why" narrative with the two charts that prove it.

Product / metrics / wk17

Why this works

Prompt

Ask for the evidence behind each claim. Starting with "find the anomaly" lets Claude scan the whole funnel for the step that actually moved instead of anchoring on the metric you happened to notice first.

Prompt

Name the segments to try. "Plan, platform, and signup source" gives the isolation a search order, so the narrative points to the one segment that explains most of the move rather than a grid of every cut.

Source

Check it against what changed. Checking the changelog and Linear over the same window turns correlation into a causal hypothesis the team can act on, not just a chart that went down.

Prompt

Set a chart limit. "Two charts that prove it" keeps the output to the before/after and the segment split that carry the argument, instead of a dashboard dump.

Get a better draft

Practice

Add an example to match. Drop an example you like into the folder and Claude matches your structure and voice.

Practice

Ask it to flag uncertainty. Add "flag anything you're not confident about" so you know where to look first when you review the draft.

Make Claude work for you

A plugin skill is a starting point. Customize it with your own practices and expertise, or save what you've done as a skill of your own. A few minutes of conversation and it runs with your standards from then on.

Make what we've done in this task so far into a skill, or edit the /metrics-review skill with my feedback.

Product / metrics

Make it repeatable

Run it every Monday morning

The "why did the number move" question comes every week whether or not you've had time to dig. Ask Claude to set up a scheduled task, or open Scheduled in the sidebar, and the customized skill writes the narrative before standup.

Set up a scheduled task for every Monday at 7am: run /metrics-review for the prior week, write the narrative and charts to Product/metrics/<week>, and flag anything that moved more than 10% week over week.

Product / metrics
Scheduled taskActive
Weekly metrics narrative

Runs /metrics-review against the prior week's data, isolates the driver, and writes the what-happened-and-why with charts to the week's folder.

Every Monday at 7:00amOpen in Claude

Share with your teammates

Your customized /metrics-review now carries your metric definitions, your segment order, and your narrative format. Share it so any PM can answer "why did this move" in your structure, and the weekly readout stays consistent no matter whose number it is.

Going forward