Loading

Write in my voice

A profile of how you write, saved as a skill.

10 minClaude Cowork
Loading

Set up

Try a plugin

The Productivity plugin ships with /memory-management so Claude can save what it learns about how you work; you'll build your own /my-voice on top. If your admin manages plugins and it's not available yet, skip this step. The prompt below works without it.

ProductivityManage tasks, plan your day, and build up memory of important context about your work. Syncs with your calendar, email, and chat to keep everything organized and on track.
Add
/memory-managementTwo-tier memory system that makes Claude a true workplace collaborator.
Open in Claude
/updateSync tasks and refresh memory from your current activity.
Open in Claude

Connect your tools

Claude is more powerful when it works directly with your systems. You control permissions and access. Learn about tool access.

Add a connector for each tool you want Claude to use.

Set your working folder

This one runs almost entirely through connectors, so the working folder is optional. If you'd rather not connect mail, export a folder of writing samples (sent emails, docs you're proud of) and point Claude at that instead. Either way, create a project so the voice profile and your later corrections stay attached.

Personal / Writing-Samples
my-voice-profile.mdApr 26, 20264 KB
all-hands-update-feb.docxFeb 12, 202622 KB
In Cowork’s chat bar:Personal / Writing-Samples

The prompt

Copy this into Claude

Read my sent messages and tell me about my tone and writing style.

Personal / Writing-Samples

Why this works

Prompt

Start simple. A short, open ask gets you a first read on your voice fast. You can sharpen it from there.

Source

Your real writing is the corpus. Reading what you actually sent, not a curated best-of, means the profile catches your real habits.

Get a better draft

Practice

Add an example to match. Drop an example you like into the folder and Claude matches your structure and voice.

Practice

Ask it to flag uncertainty. Add "flag anything you're not confident about" so you know where to look first when you review the draft.

Make Claude work for you

The first profile is a snapshot; your voice keeps moving. Every time you edit a draft Claude wrote and think "I wouldn't say it like that," feed the correction back. Tell Claude to add the rule to /my-voice, or just say "remember that" in the moment and Claude writes it into the skill's memory. Over a few weeks the profile tightens until the drafts barely need editing.

Update /my-voice with what I just changed in that draft: I never open with "Hope you're well," I use "folks" not "team," I lead with the ask before the context, and I sign off with just my first initial on internal mail. Save those as rules in the skill and add this edited draft to the examples so future drafts match it.

Personal

Make it repeatable

Refresh the profile monthly

Your writing shifts as your role does. Ask Claude to schedule the refresh, or open Scheduled in the sidebar, and Claude re-reads the last 90 days each month and merges what's new into the skill without losing the rules you've added by hand.

Set up a scheduled task for every Sunday at 6pm: re-read my sent mail and Slack from the last 90 days, update the /my-voice profile with anything new, and keep every rule I've added manually intact.

Personal
Scheduled taskActive
Refresh /my-voice

Re-reads the last 90 days of sent mail and Slack and merges anything new into /my-voice, preserving your hand-added rules.

Every Sunday at 6:00pmOpen in Claude

Share with your teammates

/my-voice is personal by design, but the pattern is worth spreading. Teammates can build their own the same way, or you can share your version with an EA or comms partner who drafts on your behalf.

Going forward