Loading

NDA triage at scale

Standard NDAs routed for signature; only exceptions hit counsel.

10 minLegalClaude Cowork
Loading

Set up

Try a plugin

The Commercial Legal plugin ships with /review and other commercial-contracting skills as a starting point, already structured to screen an NDA against your playbook and sort it green, yellow, or red so standard paper splits from the exceptions. It's one of twelve practice-area plugins for legal teams. If your admin manages plugins and it's not available yet, skip this step. The prompt below works without it.

Commercial LegalReviews vendor agreements, NDAs, and SaaS subscriptions against your sales-side or purchasing-side playbook, tracks renewals and cancel-by deadlines before they’re missed, routes escalations to the right approver, and translates reviews into summaries business stakeholders will actually read.
Add
/reviewReview a vendor agreement, NDA, or SaaS subscription against your playbook.
Open in Claude
/stakeholder-summaryTranslate a contract review into a summary the business stakeholder will actually read.
Open in Claude
/cold-start-interviewRun the cold-start interview to learn your commercial contracts practice and write your team practice profile.
Open in Claude

Connect your tools

Claude is more powerful when it works directly with your systems. You control permissions and access. Learn about tool access.

Add a connector for each tool you want Claude to use.

Google Drive
Connect
Microsoft 365
Connect
DocuSignOptional
Connect

Set the working folder

Put your standard mutual template and your NDA playbook in one folder on your machine, then in the Claude desktop app click + Add folder and select it. Save it as a project so your playbook and template are loaded once and every inbound NDA runs against the same project knowledge — Claude reads from the folder and writes the triage card back to it.

NDAs / Intake
mutual-nda-northwind.docxApr 24, 202664 KB
nda-playbook.pdfJan 6, 2026318 KB
standard-mutual-nda.docxNov 20, 202548 KB
In Cowork’s chat bar:NDAs / Intake

The prompt

Copy this into Claude

Triage this NDA against our NDA playbook. For each criterion in the playbook, mark whether this paper meets our standard. If everything passes, mark it cleared and route for signature. If anything is off-standard, list only the exceptions with a one-line reason each so counsel reviews just those.

NDAs / Intake

Why this works

Prompt

Check against your playbook. "Each criterion in the playbook" turns triage into your team's fixed checklist, so every NDA is screened the same way against positions you've already taken.

Prompt

Define the two outcomes. "Mark it cleared and route for signature" or "list only the exceptions" gives Claude a binary decision to make, which is what lets standard paper move without a lawyer touching it.

Prompt

Set a length limit. "One-line reason each" means the exception list is a scan, not a memo, so counsel opens the file already knowing which clause to go to.

Source

Let the working folder supply context. Your mutual template and NDA playbook sit in the working folder, so "our standard" means your positions on term, law, and carve-outs, not a generic checklist.

Get a better draft

Practice

Add an example to match. Drop an example you like into the folder and Claude matches your structure and voice.

Practice

Ask it to flag uncertainty. Add "flag anything you're not confident about" so you know where to look first when you review the draft.

Make Claude work for you

A plugin skill is a starting point. Customize it with your own practices and expertise, or save what you've done as a skill of your own. A few minutes of conversation and it runs with your standards from then on.

Make what we've done in this task so far into a skill, or edit the /review skill with my feedback.

NDAs

Make it repeatable

Run it on every new NDA

NDAs arrive throughout the day. Ask Claude to set up a scheduled task, or open Scheduled in the sidebar, and the customized skill checks NDAs/Intake each weekday morning and runs /review on any new files before your day starts.

Set up a scheduled task for weekdays at 9am: run /review on every file in NDAs/Intake that wasn't there on the last run. Route cleared NDAs to DocuSign for signature and move them to NDAs/Processed. For anything with exceptions, write the triage card to NDAs/Exceptions and post the list to #legal-nda-review in Slack so counsel picks it up.

NDAs
Scheduled taskActive
NDA intake triage

Each weekday morning, runs /review on files added to NDAs/Intake since the last run. Cleared paper routes to DocuSign and moves to NDAs/Processed (the executed copy lands wherever your DocuSign envelope settings already send it); exceptions get a triage card in NDAs/Exceptions and a Slack post to #legal-nda-review for counsel.

Every weekday at 9:00 AM — checks NDAs/Intake for new filesOpen in Claude

Share with your teammates

Your customized /review now carries your full playbook checklist, your approved jurisdictions, and your escalation triggers. Share it so every requester and paralegal screens NDAs the same way, and counsel only sees the paper that actually needs them.

Going forward