Loading

Offer process

Candidate email, offer fields, and a screenshare-ready deck.

10 minHRClaude Cowork
Loading

1. Set up

Try a plugin

The Human Resources plugin ships with /draft-offer and other recruiting skills as a starting point, already structured to draft the offer letter and negotiation guidance for the hiring manager. If your admin manages plugins and it's not available yet, skip this step. The prompt below works without it.

Human Resources9 skills for recruiting, onboarding, performance reviews, comp analysis, and org health reporting
Add
/draft-offerDraft the offer letter with comp details and terms
Open in Claude
/comp-analysisBenchmark a proposed offer against your comp bands
Open in Claude

Connect your tools

Claude is more powerful when it works directly with your systems. You control permissions and access. Learn about tool access.

Add a connector for each tool you want Claude to use.

Set your working folder

Drag the files you'll use (the candidate summary, your offer letter template, the comp approval, the benefits one-pager) into one folder on your machine, then give Claude access to it in the Claude desktop app. Claude reads from the folder and writes the filled offer, the email draft, and the HTML deck back to it. If you run offers regularly, create a project from the role's offers folder so your templates and tone stay attached.

Hiring / Senior-PM-Growth / offers
offer-letter-template.docxJan 12, 202654 KB
candidate-summary-ARivera.pdfApr 22, 202688 KB
comp-approval.xlsxApr 23, 202622 KB
benefits-overview-2026.pdfFeb 3, 2026410 KB
In Cowork’s chat bar:Hiring / Senior-PM-Growth / offers

2. The prompt

Copy this into Claude

Put together the offer package for our finalist. Fill out the offer fields for my review, draft a warm email to the candidate that sets up the call, and build a short HTML presentation I can screenshare on the offer call covering the role, the numbers, and why we're excited about them.

Hiring / Senior-PM-Growth / offers

Why this works

Prompt

Ask for related outputs together. Naming the email, the filled offer, and the deck in one prompt means the three artifacts agree on title, numbers, and start date because they were written together.

Prompt

Say the output is for review. "Fill out the offer fields for my review" makes the output a draft you approve, so nothing goes to the candidate or to signature until a person has checked the numbers.

Prompt

Ask for personalized content. "Why we're excited about them" pulls specifics from the candidate summary into the screenshare, so the call opens on what they bring rather than a generic pitch.

Source

Put your source files in the folder. The offer template, the approved numbers, and the benefits one-pager sit in the working folder, so the filled offer and the deck quote your real terms and land back next to them.

Get a better draft

Practice

Add an example to match. Drop an example you like into the folder and Claude matches your structure and voice.

Practice

Ask it to flag uncertainty. Add "flag anything you're not confident about" so you know where to look first when you review the draft.

3. Make Claude work for you

Tell Claude your own rules for this task, such as your email tone and your branded deck layout, then save what you've done as a skill of your own. A few minutes of conversation and it runs with your standards from then on.

Make what we've done in this task so far into a skill called /offer-package.

Hiring / Senior-PM-Growth / offers

Review the skill, and save it if Claude hasn't already.

4. Make it repeatable

Run it on a schedule

Ask Claude to set up a scheduled task, or open Scheduled in the sidebar, and /offer-package runs every weekday morning. It checks the hiring folder for candidates who moved to Offer overnight so the package is ready before you open the folder.

Set up a scheduled task for weekdays at 9am: check the hiring folder for candidates who moved to Offer overnight, run /offer-package for each, and write the email draft, filled offer, and HTML deck to Hiring/<role>/offers.

Hiring
Scheduled taskActive
Offer package on stage change

Runs /offer-package each weekday morning for any candidate who moved to Offer overnight and writes the email, filled offer, and deck to the role's offers folder.

Every Weekdays at 9am · checks the hiring folder for new Offer-stage candidatesOpen in Claude

To use a folder on your computer during a scheduled task, keep your computer on and awake with the Claude desktop app open so Claude can access it.

5. Share with your teammates

Your /offer-package skill now carries your offer template, your email tone, and your branded deck layout. Share it so every recruiter and hiring manager produces the same quality of offer artifact, and candidates get a consistent experience no matter which team is closing them.

Going forward