Loading

Create on-brand content

Blog, landing page, email, and ad copy in your voice.

10 minMarketingClaude Cowork
Loading

Set up

Try a plugin

The Marketing plugin ships with /draft-content and other content-production skills as a starting point, already structured to write from a brief and hold a voice guide. If your admin manages plugins and it's not available yet, skip this step. The prompt below works without it.

MarketingCreate content, plan campaigns, and analyze performance across marketing channels. Maintain brand voice consistency, track competitors, and report on what’s working.
Add
/draft-contentDraft blog posts, social media, email newsletters, landing pages, press releases, and case studies with channel-specific formatting and SEO recommendations.
Open in Claude
/brand-reviewReview content against your brand voice, style guide, and messaging pillars.
Open in Claude

Connect your tools

Claude is more powerful when it works directly with your systems. You control permissions and access. Learn about tool access.

Add a connector for each tool you want Claude to use.

Set your working folder

Drag the files you'll use (the campaign brief, the brand guidelines, two or three best-performing past pieces) into one folder on your machine, then point Claude at it. Claude reads from it and writes every asset back to it as separate files. If you'll produce content across multiple campaigns, create a project from the parent Content folder so the brand guide and voice rules stay attached.

Content / Spring-Launch
campaign-brief.docxApr 24, 202634 KB
brand-guidelines-2026.pdfJan 8, 20262.1 MB
top-performing-examples.docxMar 18, 202652 KB
In Cowork’s chat bar:Content / Spring-Launch

The prompt

Copy this into Claude

Draft the content set for this campaign: a blog post, landing page copy, a three-email sequence, and ad copy in three lengths. Hold our voice and the approved messaging exactly, and note anywhere the brief was thin so I know what to fill.

Content / Spring-Launch

Why this works

Prompt

Ask for every piece in one prompt. Listing every asset in one prompt means each piece pulls from the same brief and the message stays consistent.

Prompt

Tell it the guidelines are non-negotiable. "Hold our voice and the approved messaging exactly" treats the brand guide as a constraint, not inspiration, so review is about fit, not rewriting tone.

Prompt

Ask it to flag what's missing. "Note anywhere the brief was thin" turns missing inputs into an explicit list instead of invented copy you'd have to hunt down later.

Source

Put your references in the working folder. The brief, guidelines, and best-performing examples sit in the working folder, so every asset is written against your real references and saved back next to them.

Get a better draft

Practice

Add an example to match. Drop an example you like into the folder and Claude matches your structure and voice.

Practice

Ask for options. Add "draft three versions with different angles" and pick the one that works best.

Make Claude work for you

A plugin skill is a starting point. Customize it with your own practices and expertise, or save what you've done as a skill of your own. A few minutes of conversation and it runs with your standards from then on.

Make what we've done in this task so far into a skill, or edit the /draft-content skill with my feedback.

Content

Make it repeatable

Run it on every approved brief

The customized skill runs every weekday at 9am, checking the Content folder for new briefs and drafting the full content set for each. Ask Claude to set up a scheduled task, or open Scheduled in the sidebar, to set it up.

Set up a scheduled task for every weekday at 9am: check Content for new briefs and run /draft-content on each, writing the full content set to a campaign subfolder.

Content
Scheduled taskActive
On-brand content set

Every weekday at 9am, checks Content for new briefs and runs /draft-content on each, writing the blog, landing page, emails, and ad copy to a campaign subfolder.

Every weekday at 9amOpen in Claude

Share with your teammates

Your customized /draft-content now carries your voice rules, your CTA library, and your standard asset list. Share it so every writer and campaign owner produces from the same brand baseline, and review becomes about the idea, not the tone.

Going forward