Loading

On-call handoff brief

Everything that happened on your shift, written before you log off.

10 minEngineeringClaude Cowork
Loading

Set up

Try a plugin

The Engineering plugin ships with /standup and other incident-and-ops skills as a starting point, already structured to summarize a shift from the alert stream. If your admin manages plugins and it's not available yet, skip this step. The prompt below works without it.

EngineeringStreamline engineering workflows — standups, code review, architecture decisions, incident response, and technical documentation. Works with your existing tools or standalone.
Add
/standupGenerate a standup update from recent activity.
Open in Cowork
/incident-responseRun an incident response workflow — triage, communicate, and write postmortem.
Open in Cowork

Connect your tools

Claude Cowork is more powerful when it works directly with your systems. You control permissions and access. Learn about tool access.

Navigate to Customize → Connectors in Cowork to set up.

PagerDuty
Pull every page from your shift with ack time, resolution, and the alert that fired.
Connect
Slack
Read the incident channels and #support-escalations for what CS raised during the week.
Connect
GitHubOptional
List every production deploy that shipped during your shift, with the change summary.
Connect

Set your working folder

Drag the files you'll use (your handoff template, last week's brief, the runbook index) into one folder and point Cowork at it. Cowork reads the template from there and writes the brief and the watch-list back to it. Create a Cowork project from your on-call folder so the template, channel list, and severity definitions stay attached every rotation.

Platform / Oncall / 2026-W17
handoff-template.mdJan 12, 20262 KB
handoff-2026-W16.mdApr 20, 20266 KB
runbook-index.mdMar 30, 202611 KB
In Cowork’s chat bar:Platform / Oncall / 2026-W17

The prompt

Copy this into Claude Cowork

Write the on-call handoff for my shift. Cover pages and incident channels from the last 7 days, CS escalations from #support-escalations, and production deploys. For each, note status (resolved, monitoring, still open), the one-line cause if known, and what the next on-call should watch. Write it to the on-call folder and post it to #oncall.

Platform / Oncall / 2026-W17

Why this works

Prompt

Name every source you need. Pages, CS escalations, and deploys are the three things that wake the next person up; naming all three means nothing falls between systems.

Prompt

Specify the fields for each item. That triplet is exactly what the next shift needs to triage at 2am; the brief comes back already shaped that way.

Prompt

Say where the output should go. The doc is saved to the folder for the record and in #oncall so the next engineer actually sees it.

Source

Include the previous version for context. Anything you marked "monitoring" last rotation carries forward instead of getting dropped.

Get a better draft

Practice

Ask for the noisy alerts. Add "list any alert that fired more than 3 times so we can tune it" and the handoff doubles as the alert-hygiene backlog.

Practice

Ask it to link runbooks. Add "for anything still open, link the relevant runbook" so the next on-call has the fix one click away.

Make Cowork work for you

A plugin skill is a starting point. Customize it with your own practices and expertise, or save what you've done as a skill of your own. A few minutes of conversation and it runs with your standards from then on.

Make what we've done in this task so far into a skill, or edit the /standup skill with my feedback.

Platform / Oncall

Make it repeatable

Run it at rotation change

Handoff happens the same hour every week. Type /schedule in the prompt, or open Scheduled in the Cowork sidebar, and the customized skill writes the brief at the end of every rotation, whether you remembered or not.

/schedule Every Monday at 9am, run /standup over the prior 7 days of pages, #support-escalations, and prod deploys, write the handoff to Platform/Oncall/<week>.md, and post it to #oncall.

Platform / Oncall
Scheduled taskActive
Weekly on-call handoff

Runs /standup over the week's pages, CS escalations, and deploys, writes the brief to the on-call folder, and posts it to #oncall.

Every Mondays at 9:00amOpen in Cowork

Share with your teammates

Your customized /standup now carries your channel list, your status labels, and your team's handoff template. Share it so every engineer in the rotation produces the same brief, and nobody starts a shift blind because the last person was too tired to write it up.

What changes for the rotation