Loading

Open a new role

A consistent role spec without the kickoff meeting.

10 minHRClaude Cowork
Loading

1. Set up

Try a plugin

The Human Resources plugin ships with /recruiting-pipeline and other recruiting skills as a starting point, already structured to ask the intake questions in order and write to a spec template. If your admin manages plugins and it's not available yet, skip this step. The prompt below works without it.

Human Resources9 skills for recruiting, onboarding, performance reviews, comp analysis, and org health reporting
Add
/recruiting-pipelineRun the hiring-manager intake and produce a complete role specification
Open in Cowork
/interview-prepDraft the external job description from an approved role spec
Open in Cowork

Connect your tools

Claude Cowork is more powerful when it works directly with your systems. You control permissions and access. Learn about tool access.

Navigate to Customize → Connectors in Cowork to set up.

Set your working folder

Drag the files you'll use (your role spec template, the leveling guide, the team charter) into one folder on your machine, then point Cowork at it. Cowork reads from it during the intake and writes the finished spec back to it. If you open roles regularly, create a Cowork project from the parent Hiring folder so your templates and instructions stay attached.

Hiring / Senior-PM-Growth
role-spec-template.docxJan 9, 202642 KB
leveling-guide-2026.pdfFeb 2, 2026318 KB
growth-team-charter.docxMar 18, 202661 KB
In Cowork’s chat bar:Hiring / Senior-PM-Growth

2. The prompt

Copy this into Claude Cowork

I'm opening a new role on my team. Walk me through the intake: what this person will own, the must-have versus nice-to-have skills, the level and reporting line, and what good looks like at 90 days. Push back where I'm vague. Then write the role spec in our standard format and list what's still open for the recruiter.

Hiring / Senior-PM-Growth

Why this works

Prompt

Ask to be interviewed before it drafts. "Walk me through the intake" makes the conversation the deliverable, so the spec is built from your answers rather than guessed from a job title.

Prompt

Give permission to push back. "Push back where I'm vague" gives Cowork permission to do what a good recruiter does: notice when "strong communicator" needs to become a testable signal.

Prompt

List open questions separately. Asking for "what's still open for the recruiter" keeps undecided comp bands or location flex out of the spec and on a short list for the live sync.

Source

Put your templates in the working folder. Your spec template and leveling guide sit in the working folder, so "our standard format" and the level definition mean the same thing for every manager who runs this.

Get a better draft

Practice

Add an example to match. Drop an example you like into the folder and Cowork matches your structure and voice.

Practice

Ask it to flag uncertainty. Add "flag anything you're not confident about" so you know where to look first when you review the draft.

3. Make Cowork work for you

A plugin skill is a starting point. Customize it with your own practices and expertise, or save what you've done as a skill of your own. A few minutes of conversation and it runs with your standards from then on.

Make what we've done in this task so far into a skill, or edit the /recruiting-pipeline skill with my feedback.

Hiring

4. Make it repeatable

Run it whenever a headcount is approved

A new req gets approved, the intake should be waiting for the hiring manager. Type /schedule in the prompt, or open Scheduled in the Cowork sidebar, and the customized skill starts the conversation whenever a new role folder appears under Hiring.

/schedule Weekdays at 9am, check Hiring for any new subfolder, run /recruiting-pipeline in each one, and save the intake transcript and finished role spec there.

Hiring
Scheduled taskActive
New role intake

Runs /recruiting-pipeline in every new subfolder under Hiring and writes the intake transcript and finished spec to that role's folder.

Every Weekdays at 9amOpen in Cowork

5. Share with your teammates

Your customized /recruiting-pipeline now carries your intake questions, your leveling guide, and your spec template. Share it so every hiring manager runs the same intake, and recruiting receives a complete spec before the first call instead of after it.

Going forward