1. Describe the task
Grant Claude access to your desktop. It sees the same chaos you do: scattered screenshots, project folders with cryptic names, downloads you never moved. It reads through everything and sorts it into a clean folder structure.
Come back to a tidy desktop and a summary of what went where.
Please help organize my desktop. Evaluate all of the scattered files and organize based on the contents inside of them.
2. Give Claude context
To organize files on your computer, start the task in Claude Desktop and grant it access to your desktop or a folder. Claude reaches those files through the desktop app while it's open.
Required context
To get started:
- Download Claude Desktop(opens in new tab) and start a new task
- Grant desktop or folder access when prompted
- Mention anything Claude shouldn't touch, like the folder for a project you're in the middle of
3. What Claude creates
Claude scans your desktop, categorizes each file, and creates a folder structure. You'll see progress updates as it works and a summary of what changed.
I'd be happy to help organize your desktop! Let me first take a look at what's currently there.
Running command...
That's quite a cluttered desktop! I can see you have a mix of project folders, screenshots, photos, and documents scattered around. Let me sort through these.
Before: 180+ items scattered across your desktop
After: 5 clean folders
- Screenshots — 19 screenshots
- Photos — 53 photos
- Videos — 18 video files
- Documents — 24 items (notes, CSVs, forms)
- Projects — 75 code project folders
Cleaned up
- Removed 3 empty junk files
- Removed 4 empty folders
- Consolidated backup folders into Documents
Your desktop should now be much easier to navigate!
4. Follow up prompts
Continue the conversation with Claude to refine, expand, or explore further.
Reorganize by your own logic
Apply your own categories instead of the defaults. If you organize by client, by date, or by project phase, tell Claude and it will restructure.
"Actually, split the Projects folder by language — Python projects in one folder, JavaScript in another, and everything else in misc."
Find something you lost
Claude remembers what it moved and where. If you're hunting for a file in the new structure, ask.
"Where did that budget spreadsheet end up? I think it was called Q3_budget or something like that."
Create an ongoing system
Set up folder conventions you can maintain. One cleanup helps, but a system keeps things tidy going forward.
"Set up a Downloads folder too, and show me a simple system for where new files should go so this doesn't pile up again."
5. Tricks, tips, and troubleshooting
Where Claude works on your files
Claude reaches only the folders you've connected, with the permissions you've set. A task that runs in the cloud reads and writes those files through the Claude Desktop app, so start it from the desktop app and keep the app open.
Start with one area if you're nervous
If granting full desktop access feels like too much, give Claude access to just your Downloads or Documents folder first. You can always expand access once you see how it works.
Be specific about what you want to keep
Claude will ask before deleting anything that looks important, but if you know certain file types are always junk (like .tmp files or duplicate downloads), mention that upfront. What you get back depends on what you put in: the clearer your rules, the more Claude can do without checking in. When the summary appears, give it a quick check before you call the job done: confirm the Cleaned up list only removed real junk, and open a file or two in the new folders to make sure they landed where you'd look for them. Match the check to the stakes: a skim is enough for screenshots, but a tax form or a contract deserves a closer look.
Start another task while this one runs
Organizing a full desktop takes a while. Start another task from the sidebar for other work. The dot or icon beside this task in the sidebar changes when it needs attention.
6. Ready to try for yourself?
The next time your desktop gets cluttered, open Claude and let it handle the sorting.