Loading

Organize files in Google Drive

Claude in Chrome sorts through your Drive, creates a folder structure, moves files where they belong, and flags duplicates and old files for you to review. You approve the changes instead of doing the sorting yourself.

15 minPersonalClaude in Chrome
Organize files in Google Drive result

1. Describe the task

Years of files piling up in Google Drive—downloads you never sorted, documents people shared with you, old project folders mixed with random screenshots. The task of organizing it feels endless, so it never happens. Claude in Chrome can navigate your Drive, create a folder structure, and move files where they belong while you do something else.

Tell Claude what kind of organization you want, or let it figure out a structure based on what's there. You review the results instead of doing the sorting yourself.

I need to organize my Google Drive by reviewing all files and creating a logical folder structure.

What to do:

  • Scan through my Drive including Downloads, Shared with me, and the root level
  • Create appropriately named folders based on what you find (e.g., by project, file type, or year)
  • Move files into the folders you create
  • Flag anything you're unsure about or think I should delete

Before moving files: Show me your proposed folder structure and any files you're uncertain about. I'll review before you finalize.

2. Give Claude context

Claude works directly in your Google Drive through the browser—the same interface you'd use. It can see your files, create folders, and move things around without downloading or uploading anything.

Required context

Log into Google Drive before starting. If you have specific folders you want to preserve or a naming convention you prefer, mention that in your prompt.

If your Drive is very large, consider asking Claude to start with one section—like just your Downloads or just files from the past year. You can expand from there.

3. What Claude creates

Claude reports what it organized, what it moved, and what needs your decision before going further.

Drive Organized

847 files sorted | 12 folders created | 23 items need your review

I went through everything in your Drive and created a structure based on what I found. Here's the new layout:

New Folder Structure

FolderFilesWhat's in it
Work156Documents with company names, meeting notes, presentations
Finance89Tax docs, receipts, bank statements, invoices
Photos234Images and screenshots, organized by year
Personal67Travel docs, medical records, insurance
Projects145Grouped by project name where I could identify one
Reference52Manuals, guides, saved articles
Shared With Me73Files owned by others (can't move these, but grouped the view)
Archive0Empty for now—waiting for your approval on old files

Needs Your Review

Duplicates Found (8 sets)

  • Budget_2023.xlsx — 3 versions, newest is from October 2023
  • Resume.pdf — 4 versions across folders
  • Project_Proposal.docx — 2 identical copies

I haven't deleted anything. Say the word and I'll keep the newest version of each.

Old Files to Consider Archiving (12 files)

  • 6 documents last opened in 2021 or earlier
  • 4 spreadsheets from a project that looks finished
  • 2 PDFs that appear to be outdated versions of current docs

Couldn't Categorize (3 files)

  • Document (3).docx — Appears to be meeting notes but no clear project
  • Untitled.gdoc — Blank document
  • scan0042.pdf — Scanned document, can't determine content

Everything Else

Sorted and in place.

Want me to handle the duplicates, move the old files to Archive, or rename the unclear ones?

4. Follow up prompts

Continue the conversation with Claude to refine, expand, or explore further.

Remove the duplicates

Clean up redundant copies once you've confirmed which version to keep. Claude can move them to the trash in bulk or one at a time.

Go ahead and move the duplicate files you found to the trash. Keep the most recent version of each.

Archive old files

Move untouched files out of your main view without deleting them. Useful for anything you might need later but don't want cluttering your folders.

Move everything that hasn't been opened in over a year to an Archive folder. I'll look through it later but get it out of my main view.

Rename files consistently

Replace generic names with descriptive ones based on file contents. Easier to search later.

A lot of these files have useless names like 'Document (3)' or 'Screenshot 2023-04-12'. Can you rename them based on what's actually in them?

5. Tricks, tips, and troubleshooting

Save your organization system as a skill

Once you've refined your folder structure preferences, ask Claude to save your prompt as a skill with a name like drive-organize. Include your preferred folder names and file categories so future cleanups match your system. Next time, type "/" and select it. If you still have the classic side panel, click the shortcut icon below your prompt to save it as a shortcut instead.

Schedule monthly maintenance

To run this workflow on a schedule, open Claude Desktop and set up a scheduled task with the same prompt, plus a line asking Claude to use Claude in Chrome. Set the task to require your computer. It works only while your computer is awake, with Claude Desktop and Chrome open. Claude runs the workflow automatically and notifies you when there's something to review. This keeps a regular scan for new unsorted files and duplicates to keep your Drive organized long term.

Check the list before you delete

The first prompt on this page asks Claude to flag anything it thinks you should delete. Check that list before you ask Claude to remove duplicates, because Claude may not ask again for each file. Have Claude move files to the trash, and empty the trash yourself. New chats often start in Auto mode, where Claude may act without asking. For more control, switch to "Manual" ("Manually approve" in some menus) and choose "Allow once" instead of allowing the whole site. One approval can still cover several steps. If you still have the classic side panel, use "Ask before acting" rather than "Act without asking," and read the plan before you approve it.

6. Ready to try for yourself?

Claude in Chrome is available to all paid subscribers. Install the extension and open Google Drive in Chrome. Claude works with your existing login—no API keys or integrations to set up. Start with one folder to see how it organizes before tackling your whole Drive.