Loading

Organize your legal workflows using Projects

Stop explaining your review standards for every contract. Claude Projects let you upload your playbooks once and reference them automatically across hundreds of reviews.

15 minLegalClaude

1. Describe the task

Contract reviews at scale demand consistency, but playbooks live in shared drives and tribal knowledge stays in senior associates' heads. Projects in Claude solve this by giving you persistent context. Upload your playbook, templates, and term lists once, and Claude references them automatically in every conversation within that Project. This prompt will help you create project instructions for your team.

I'm setting up a Project for NDA reviews at our firm. We handle about 30 NDAs a week and I want Claude to reference our standard terms, flag deviations, and maintain consistency in our review comments.

I've uploaded our NDA playbook, our standard mutual NDA template, and our list of unacceptable terms. Analyze these documents and create an NDA Review Standards Guide that captures our voice, tone, and structure we use throughout our writing. Make this a professional reference document I can upload to the Project knowledge, so Claude can reference it during every review.

Then help me craft optimized project instructions I can paste into the custom instructions field—instructions that tell Claude to reference the standards guide and apply our approach.

2. Give Claude context

Add your documents or connect your document storage so Claude can access your playbooks, templates, and term lists directly. The more complete your reference materials, the more accurately Claude captures your firm's standards and approach.

Required context

Upload core reference materials: At minimum, provide your review playbook or guidelines, a standard template showing your preferred language, and any lists of prohibited or flagged terms.

Optional context

Enable Google Drive integration: Claude can pull your playbooks, templates, and term lists directly from shared drives.

Other Document connectors. If you use other document storage, you can connect Microsoft 365, Notion, and Box accounts, or use other connectors to access your documentation.

Sample redlines or review comments: If you have examples of completed reviews, these help Claude learn your commenting style and severity calibrations.

3. What Claude creates

Claude analyzes your reference materials, identifies patterns in your review approach, and produces two files: a standards guide for your Project knowledge and ready-to-paste custom instructions.

I've analyzed your NDA playbook, mutual template, and unacceptable terms list. Here's what I found:

Patterns in your review approach:

Your firm uses a direct, business-impact focused tone that's solution-oriented rather than just flagging problems. Comments follow a consistent three-part structure: issue identification, risk level, and recommendation with alternative language. Severity indicators are calibrated to actual risk, and terminology stays consistent across documents.

I've created two files for your NDA Review Project:

1. NDA Review Standards Guide (Word document)

A 7-page professional reference document that captures Meridian's approach, including:

  • Voice and tone principles with specific examples
  • Three-part comment structure with sample markup
  • Severity indicator definitions and usage guidelines
  • Complete standard terms reference (confidential information definition, carve-outs, survival periods, return/destruction standards)
  • Unacceptable terms tables organized by Critical and High risk
  • Inappropriate scope expansion flags
  • Escalation triggers
  • Quality standards checklist

2. Project Instructions (Markdown file)

Ready-to-paste custom instructions that tell Claude to reference the Standards Guide for every review, apply the three-part comment structure consistently, use correct severity indicators, flag escalation triggers explicitly, and run a quality checklist before delivering.

[Project instructions .md]

To set up your Project:

  1. Create a new Project in Claude
  2. Upload the Standards Guide to Project knowledge
  3. Paste the instructions from the markdown file into the custom instructions field
  4. Optionally add your standard mutual NDA template for comparison reference

Each review will now reference your standards automatically.

4. Follow up prompts

Continue the conversation with Claude to refine, expand, or explore further.

Test the setup with a real NDA in a Project

Create a new Project, upload the Standards Guide to the knowledge base, and paste your custom instructions into the Project settings. Upload an NDA to see how Claude applies your standards, then refine any instructions that need adjustment.

Here's an NDA we received yesterday from a potential vendor. Review it against our standards guide and flag any deviations. Format your comments the way our associates would, with risk level and recommended alternative language for each issue.

Expand to other contract types

Once your NDA workflow is running, replicate the approach for other high-volume agreements.

We also review about 15 MSAs per month. I'm uploading our MSA playbook and template. Create a separate standards guide for MSA reviews following the same structure as the NDA guide, and give me project instructions I can use for a new MSA Review Project.

Create a training resource for new associates

Turn your systematized approach into onboarding material.

Based on the NDA standards guide, create a training document for new associates joining the contracts team. It should explain our review philosophy, walk through the workflow, and include 3-4 annotated examples showing how we'd handle common issues. Make it something they can reference during their first few weeks.

5. Tricks, tips, and troubleshooting

Start with your best-documented process

If your playbook is thorough and your templates are up to date, Claude's standards guide will be stronger. If you're working from informal tribal knowledge, consider using this as an opportunity to formalize your approach first, then have Claude systematize it.

Teams can share Projects and their configurations

On Team and Enterprise plans, share the Project so colleagues get the same setup. Everyone reviews against identical standards without each person configuring their own approach. When standards change, update the knowledge base once, and the change propagates to all users.

Test with real documents before going live

After setup, run 3-5 already reviewed NDAs through the Project and compare Claude's output to how your actual associates handled them. Note where Claude misses nuance or applies the wrong severity level, then refine your custom instructions. Ten minutes of calibration prevents hundreds of inconsistent reviews.

Claude can work in your file formats

Legal documents typically need to stay in .docx for redlining and collaboration. Claude can analyze Word documents and produce outputs in the same format, so deliverables slot directly into your existing workflow without conversion.

Marketing teams can document brand voice. Finance teams can capture reporting standards. Research teams can codify methodology. The output becomes infrastructure for consistent AI-assisted work across any domain with established practices.

6. Ready to try for yourself?

Upload your NDA playbook and get started with your first Project. Once you've calibrated the workflow, you can expand to MSAs, vendor agreements, employee contracts, and build Projects for every high-volume legal process.