Loading

Outside counsel management

Off-pattern entries and budget drift surfaced before the partner call.

10 minLegalClaude Cowork
Loading

Set up

Connect your tools

Claude is more powerful when it works directly with your systems. You control permissions and access. Learn about tool access.

Add a connector for each tool you want Claude to use.

iManage
Matter files, budgets, and invoice history so the variance check runs against the system of record.
Connect
NetDocuments
Matter workspaces and billing detail so off-pattern entries are checked against your guidelines, not a sample.
Connect
Microsoft 365
The variance table lands as Excel and the talking points as Word, ready for the partner conversation.
Connect

Set the working folder

Put your outside counsel billing guidelines and the matter budget tracker in one folder on your machine, then in the Claude desktop app choose Add folder and select it. Save it as a project so your guidelines, instructions, and memory stay attached for the next firm review — Claude reads from the folder and writes the variance table and talking points back to it.

Legal-Ops / OC-Review-Q2
outside-counsel-billing-guidelines.pdfJan 6, 2026312 KB
matter-budgets-FY26.xlsxApr 30, 202688 KB
In Cowork’s chat bar:Legal-Ops / OC-Review-Q2

The prompt

Copy this into Claude

Pull the billing and matter data for this firm from the connected matter system. Flag entries that are off-pattern against our billing guidelines, list every matter drifting against its budget with the variance and driver, and draft the talking points for the relationship-partner conversation.

Legal-Ops / OC-Review-Q2

Why this works

Prompt

Check against your guidelines, not a generic rule. "Off-pattern against our billing guidelines" means the flag is your block-billing or staffing rule, not a textbook one.

Prompt

Ask for the variance and the driver. A matter over budget is a number; why it's over is the conversation, so each row names the activity that pushed it.

Prompt

End with the deliverable. "Draft the talking points" turns the analysis into the prep you'd write anyway, so the partner conversation starts from substance.

Source

Pull from the matter system directly. The iManage or NetDocuments connector means the review covers every matter and invoice, not the ones that made it into a spreadsheet.

Get a better draft

Practice

Add an example to match. Drop a prior partner-review memo into the folder and Claude matches your structure and tone.

Practice

Ask it to flag uncertainty. Add "flag anything you're not confident about" so you know which entries to verify against the invoice before you raise them.

Make Claude work for you

Once the prompt is producing the review the way you want, tell Claude your variance thresholds and your talking-point format, then turn what you've done into your own skill. A few minutes of conversation and it runs with your guidelines and format from then on.

Make what we've done in this task so far into a skill called /counsel-spend-review.

Legal-Ops / OC-Review-Q2

Review the skill, and save it if Claude hasn't already.

Make it repeatable

Run it before every partner review

The variance table and talking points should be waiting before the partner review, not built the night before. Ask Claude to set up a scheduled task, or open Scheduled in the sidebar, and /counsel-spend-review runs monthly across every panel firm.

Set up a scheduled task for the 1st of each month at 8am: run /counsel-spend-review for every firm on the panel and write the variance table and talking points to a subfolder named for the firm.

Legal-Ops / OC-Review-Q2
Scheduled taskActive
Outside counsel spend review

Runs /counsel-spend-review for every panel firm and writes the variance table and talking points to a per-firm subfolder.

Every 1st of each month at 8amOpen in Claude

To use a folder on your computer during a scheduled task, keep your computer on and awake with the Claude desktop app open so Claude can access it.

Share with your teammates

Your /counsel-spend-review skill now carries your billing guidelines, your variance thresholds, and your talking-point format. Share it so legal ops and the in-house owners run every firm the same way, and the partner conversation starts from the same prep.

Going forward