Loading

Pattern consistency audit

Every existing surface that already solves this, before you design a new one.

10 minDesignClaude Cowork
Loading

Set up

Try a plugin

The Design plugin ships with /design-handoff and other design-system skills as a starting point, already structured to inventory components and cross-reference where they live. If your admin manages plugins and it's not available yet, skip this step. The prompt below works without it.

DesignAccelerate design workflows — critique, design system management, UX writing, accessibility audits, research synthesis, and dev handoff. From exploration to pixel-perfect specs.
Add
/design-handoffGenerate developer handoff specs from a design.
Open in Claude
/research-synthesisSynthesize user research into themes, insights, and recommendations.
Open in Claude

Connect your tools

Claude is more powerful when it works directly with your systems. You control permissions and access. Learn about tool access.

Add a connector for each tool you want Claude to use.

Figma
Search your component libraries and shipped files for every instance of the pattern.
Connect
GitHub
Find where the pattern is implemented in the product and who owns that surface.
Connect
AmplitudeOptional
Pull engagement and conversion for each surface so the recommendation is grounded in data.
Connect

Set your working folder

Drag the files you'll use (a Figma export of the design system, screenshots of the surfaces you already know about, the product sitemap) into one folder and point Claude at it. Claude reads from it and writes the audit back to it. Create a project from your design-system folder so the component inventory and ownership map stay attached for every audit.

Design-system / Audits / inline-filter
component-inventory.mdMar 18, 202642 KB
search-results-current.pngApr 26, 2026410 KB
surface-ownership.csvFeb 9, 20268 KB
In Cowork’s chat bar:Design-system / Audits / inline-filter

The prompt

Copy this into Claude

Before I propose a new inline-filter pattern for the search results page, find every surface in our product using something similar (chips, segmented controls, dropdown filters, faceted sidebars). For each, show a screenshot or Figma link, note which team owns it and how it performed (engagement or conversion if we have it). Tell me which pattern to reuse and why.

Design-system / Audits / inline-filter

Why this works

Prompt

Name the variants to search for. Chips, segmented controls, dropdowns, facets are how the same intent shows up under different names; naming them widens the search.

Prompt

Ask for the owner. You'll need to talk to that team either way; the audit doubles as your stakeholder list.

Prompt

Back the recommendation with data. "How that surface performed" turns the recommendation from taste into evidence for the design crit.

Source

Put your reference list in the folder. Claude starts from your component list, then checks the live product for what's drifted.

Get a better draft

Practice

Ask for the consolidation plan. Add "if I should reuse one, list which other surfaces should migrate to it too" and the audit becomes a design-system roadmap item.

Practice

Add a screenshot of the destination. Drop a screenshot of where the pattern is going and Claude weighs fit, not just precedent.

Make Claude work for you

A plugin skill is a starting point. Customize it with your own practices and expertise, or save what you've done as a skill of your own. A few minutes of conversation and it runs with your standards from then on.

Make what we've done in this task so far into a skill, or edit the /design-handoff skill with my feedback.

Design-system / Audits

Make it repeatable

Make it the default first step

This audit should run before any new pattern enters review. Save it as a skill the whole design org can call with one line, swapping the pattern name each time, so "did we check what already exists" stops being a crit-week surprise.

Save this as /pattern-audit. It should take a pattern name, search Figma, the codebase, and Amplitude for existing instances, and write the side-by-side with a reuse recommendation to Design-system/Audits/<pattern>.md.

Design-system / Audits

Share with your teammates

Your customized /pattern-audit now carries your component inventory, your ownership map, and your performance lookups. Share it so every designer runs the same check before crit, and the design system stops growing five ways to do one thing.

What changes for design crit