Loading

Performance review administrator

Your perf framework published as a skill every manager runs.

10 minHRClaude Cowork
Loading

Set up

Try a plugin

The Human Resources plugin ships with /performance-review and other people-ops skills as a starting point, with templates for a self-assessment, a manager review, and calibration prep. If your admin manages plugins and it's not available yet, skip this step. The prompt below works without it.

Human ResourcesStreamline people operations — recruiting, onboarding, performance reviews, compensation analysis, and policy guidance. Maintain compliance and keep your team running smoothly.
Add
/performance-reviewStructure a performance review with self-assessment, manager template, and calibration prep.
Open in Claude
/org-planningHeadcount planning, org design, and team structure optimization.
Open in Claude

Connect your tools

Claude is more powerful when it works directly with your systems. You control permissions and access. Learn about tool access.

Add a connector for each tool you want Claude to use.

Gusto
Pull the roster, reporting lines, and review-cycle dates so the packet is built for the right people.
Connect
AsanaOptional
Read the review-cycle tasks and deadlines so nothing slips between self-review and calibration.
Connect
Google Drive
Connect

Set your working folder

Drag the files you'll use (your performance framework, the rating definitions, the review template, the cycle instructions you send managers) into one folder on your machine, then give Claude access to it in the Claude desktop app. Claude reads from it to build the skill and writes the skill file back to it. If you administer the cycle each half, create a project from that folder so the framework, instructions, and memory stay attached.

People / perf-cycle
performance-framework-2026.pdfJan 5, 2026512 KB
rating-definitions.docxJan 5, 202638 KB
review-template.docxJan 5, 202644 KB
manager-cycle-instructions.pdfMar 30, 2026126 KB
In Cowork’s chat bar:People / perf-cycle

The prompt

Copy this into Claude

Help me build a /manager-review skill for our managers. The skill should walk a manager through gathering input, scoring against our competencies, and drafting the review in our template. It should quote our rating definitions verbatim and never invent criteria that aren't in the framework.

People / perf-cycle

Why this works

Prompt

Ask for a reusable process. "Help me build a /manager-review skill" makes the output the reusable process, so you author it once and every manager inherits the same steps.

Prompt

Say what it must not make up. "Quote our rating definitions verbatim and never invent criteria" keeps the skill anchored to the document in the folder, so calibration is comparing like with like.

Prompt

List the steps in order. Listing gather input, score, then draft tells Claude the order your cycle instructions expect, so the skill matches the process you already trained managers on.

Source

Let the working folder supply context. The framework, rating definitions, and template sit in the working folder, so the skill is built from your current cycle documents. When you replace them, ask Claude to update the skill.

Get a better draft

Practice

Add an example to match. Drop an example you like into the folder and Claude matches your structure and voice.

Practice

Ask it to flag uncertainty. Add "flag anything you're not confident about" so you know where to look first when you review the draft.

Make Claude work for you

The first version of the skill is a starting point. Tell Claude what to change, such as how it quotes your rating language or fills in your template, then save the updated skill. A few minutes of conversation and it runs with your standards from then on.

Edit the /manager-review skill with my feedback.

People / perf-cycle

Make it repeatable

Run it when the cycle opens

Ask Claude to set up a scheduled task, or open Scheduled in the sidebar. Claude drafts an update to /manager-review from the latest framework in the folder, along with the kickoff note asking every manager to run the skill.

Set up a scheduled task for every Monday at 9am: if new cycle files are in People/perf-cycle, refresh /manager-review from those files and draft the kickoff note with instructions for managers.

People / perf-cycle
Scheduled taskActive
Perf cycle kickoff

Drafts an update to /manager-review from People/perf-cycle and the manager kickoff note when new cycle files are in the folder.

Every Monday at 9:00amOpen in Claude

To use a folder on your computer during a scheduled task, keep your computer on and awake with the Claude desktop app open so Claude can access it.

Share with your teammates

Your /manager-review skill now carries your framework, your rating language, and your template. Share it so every people manager runs the same process, and calibration compares reviews that were written against the same bar.

Going forward