Loading

Pipeline reviews

At-risk deals flagged, with the why.

10 minSalesClaude Cowork
Loading

1. Set up

Try a plugin

The Sales plugin ships with /pipeline-review and other forecast-hygiene skills as a starting point, already structured to score opps and call out risk. If your admin manages plugins and it's not available yet, skip this step. The prompt below works without it.

SalesProspect, craft outreach, and build deal strategy faster. Prep for calls, manage your pipeline, and write personalized messaging that moves deals forward.
Add
/pipeline-reviewAnalyze pipeline health — prioritize deals, flag risks, get a weekly action plan.
Open in Cowork
/call-prepPrepare for a sales call with account context, attendee research, and suggested agenda.
Open in Cowork

Connect your tools

Claude Cowork is more powerful when it works directly with your systems. You control permissions and access. Learn about tool access.

Navigate to Customize → Connectors in Cowork to set up.

Set your working folder

Drag the files you'll use (this week's pipeline export, last week's review doc, your stage definitions) into one folder on your machine, then point Cowork at it. Cowork reads from it and writes the scored sheet and review doc back to it. If you run pipeline weekly, create a Cowork project from that folder so your stage criteria, instructions, and memory stay attached.

Pipeline / 2026-W17
pipeline-export-W17.xlsxApr 26, 202688 KB
review-doc-W16.docxApr 20, 202631 KB
stage-exit-criteria.pdfJan 6, 202652 KB
In Cowork’s chat bar:Pipeline / 2026-W17

2. The prompt

Copy this into Claude Cowork

Score each open opp in this week's pipeline on stage hygiene, whether there's a real next step, and how long it's sat in stage. Flag the at-risk deals and say why in one line each, then write the manager-ready review doc for our Monday pipeline meeting.

Pipeline / 2026-W17

Why this works

Prompt

Spell out your scoring criteria. "Hygiene, real next step, age in stage" gives Cowork the rubric your manager uses, so the score means something in the meeting instead of being a generic health number.

Prompt

Set a length limit per item. "Say why in one line each" keeps the at-risk section scannable, so the meeting time goes to the deals that need it rather than reading paragraphs.

Prompt

Ask for the write-up alongside the data. "Manager-ready review doc" tells Cowork to write the narrative around the scores, the part you'd otherwise type up Sunday night.

Source

Put your reference docs in the folder. Your stage exit criteria and last week's review doc sit in the working folder, so hygiene is scored against your definitions and the doc follows the format your manager already expects.

Get a better draft

Practice

Add an example to match. Drop an example you like into the folder and Cowork matches your structure and voice.

Practice

Ask it to flag uncertainty. Add "flag anything you're not confident about" so you know where to look first when you review the draft.

3. Make Cowork work for you

A plugin skill is a starting point. Customize it with your own practices and expertise, or save what you've done as a skill of your own. A few minutes of conversation and it runs with your standards from then on.

Make what we've done in this task so far into a skill, or edit the /pipeline-review skill with my feedback.

Pipeline

4. Make it repeatable

Run it before the Monday meeting

The review should be waiting before the meeting, not built during it. Type /schedule in the prompt, or open Scheduled in the Cowork sidebar, and the customized skill scores the pipeline and writes the doc every Monday morning.

/schedule Every Monday at 8am, run /pipeline-review against the current Salesforce pipeline and write the scored sheet and review doc to a new folder under Pipeline named for the week.

Pipeline
Scheduled taskActive
Monday pipeline review

Runs /pipeline-review against the current Salesforce pipeline and writes the scored sheet and review doc to a weekly folder.

Every Monday at 8:00 AMOpen in Cowork

5. Share with your teammates

Your customized /pipeline-review now carries your stage criteria, your at-risk thresholds, and your review doc format. Share it so every rep scores their own pipeline the same way, and the team meeting reads from one consistent doc per rep.

Going forward