Loading

Plan your career path

Map the jobs you want to a career plan—skill gaps, timelines, people to contact, and specific next steps.

15 minEducationClaude
Plan your career path result

1. Describe the task

Claude brings deep knowledge of job markets, industry trajectories, and skill trends that aren't obvious from job postings alone. Paired with your resume and goals, this expands your career horizons while developing the strategic thinking skills to navigate future transitions.

Tell Claude about your career goals and provide your resume—it will map out a strategic path forward.

I'm a sophomore at UC Berkeley targeting these roles:

  • Associate Product Manager at a music streaming company - https://musicstreaming.example/careers/apm
  • Product Designer at a design collaboration platform - https://designplatform.example/careers/designer
  • UX Researcher at a travel platform - https://travelplatform.example/careers/researcher

After analyzing my resume against these roles, build:

Action Tracker (Google Doc): Forward-looking planner showing what to do next. Include skill gaps with projects to build, timeline with semester/year/grad milestones, networking targets, learning roadmap, and local resources. Tight spacing, scannable, built for weekly planning.

Skills Portfolio Log (Excel): Backward-looking evidence bank showing what I've done. Log completed projects with metrics, skills inventory with proof points, quantified achievements, learning completions, and STAR stories tagged by competency. Built for mining resume bullets and cover letters.

2. Give Claude context

Equip Claude with your career materials and enable the tools it needs to analyze real-time job markets and provide strategic, personalized recommendations.

Required context

Toggle on the Google Drive integration to give Claude access to your resume.

The Google Drive integration lets Claude read your resume straight from Drive, so you don't have to upload it as a PDF.

ResumeDOC

Optional context

Make sure Web Search is enabled so Claude can search the web for current information. If you have the new Claude experience, there's no web search toggle. Claude searches the web when it helps.

3. What Claude creates

Claude will analyze your resume against your target jobs and create two planning documents: an action-oriented roadmap and a detailed skills tracking system—both professionally formatted and built for ongoing use.

Perfect! I've created a complete career planning system for you. Here's what I built:

Career Action Tracker (DOCX) Forward-looking planning tool - Dense, scannable, built for weekly review:

  • Target Roles Analysis: Side-by-side gap analysis for APM (music streaming), Product Designer, and UX Researcher positions with color-coded priority levels
  • Skill-Building Projects: 5 concrete projects with timelines and status tracking:
    • Music Mood Predictor (Python/ML - Feb-Mar 2025)
    • SQL for Product Analytics (Jan-Feb 2025)
    • PRD: Campus Discovery Feed (Mar 2025)
    • Design System Component (Apr 2025)
    • Travel Survey Research (Summer 2025)
  • Timeline & Milestones: Semester-by-semester roadmap from Spring 2025 → Graduation May 2027 with critical deadlines
  • Networking Strategy: Target companies (Spotify, Figma, Airbnb, SoundCloud) with specific contact angles and status tracking
  • Learning Roadmap: 5 key topics (SQL, PRDs, A/B testing, Statistics, Design Systems) with time estimates and checkboxes
  • Local Resources: Berkeley-specific on-campus resources and Bay Area networking events

Skills Portfolio Log (XLSX) Backward-looking evidence bank - 5 comprehensive tabs:

  • Project Log: 5 completed projects with metrics, tools, deliverables, team size, and portfolio links
  • Skills Inventory: 19 skills across categories with proficiency levels (color-coded), proof points, and evidence. Includes: Design Tools (Figma, XD, Miro, Canva), Research Methods (interviews, usability testing, surveys), Technical Skills (Python, SQL, JavaScript, HTML/CSS), Soft Skills (presentation, collaboration, writing)
  • Quantified Achievements: 12 resume-ready bullets with context and metrics
  • STAR Stories: 7 detailed behavioral interview stories mapped to competencies (Problem Solving, Leadership, Ambiguity, Collaboration, Feedback, Data-Driven, Initiative)
  • Learning Log: 12 completed/in-progress courses, books, and workshops with dates and certifications

Both documents are dense, functional, and interconnected - the tracker tells you what to build next, the portfolio logs what you've already done for easy mining when writing applications.

View your Career Action Tracker

4. Follow up prompts

Continue the conversation with Claude to refine, expand, or explore further.

Prepare for coffee chats

Come prepared with informed questions and connect your experience to what matters for that conversation. Ask Claude to help research the role context, company, and industry.

I'm meeting a product manager from the streaming company next week. Research the company's product philosophy and competitive positioning, and then create a prep sheet with questions to help me understand their challenges, as well as aspects of my background that are important to highlight.

Draft differentiated application materials

Claude can teach you how to adapt your materials for different roles and what makes them effective.

Using my portfolio log, show me how to adapt my resume for PM, design, and research roles—what should I emphasize for each?

Update with new goals

Claude can revise your career plan when priorities shift or new opportunities emerge, maintaining the structure while adapting content to changed circumstances.

I just discovered UX writing roles that combine my interests. Can you analyze this job posting and update my action plan to include this career path?

5. Tricks, tips, and troubleshooting

Understand AI's role in your target career

While exploring your career path, learn how AI is already reshaping that field. The Anthropic Economic Index lets you see AI adoption patterns across hundreds of occupations—revealing whether people in your target roles are using AI to augment their work (collaborating with AI as a thinking partner) or automate tasks (delegating routine work entirely).

Understanding this distinction helps you build the right skills: roles heavy on augmentation require strong judgment and creative direction, while automation-focused work demands technical fluency in managing AI systems. Use the job explorer to investigate your target occupations, then ask Claude to help you identify which skills will matter most as AI transforms the field.

Track your ongoing career work

Create a Project and upload your resume, action tracker, and skills log once to the Project Knowledge. Every conversation in that Project automatically has access to everything—you won't need to re-upload or re-explain context. Claude's Memory feature allows it to learn from your conversations within a project, remembering your career priorities, target roles, and preferences to build upon previous discussions.

Use instructions in your career conversations

Add project instructions to a Project to shape how Claude engages with your questions. For example, ask Claude to respond like a career counselor: when you express doubts, Claude asks clarifying questions, and when you propose ideas, Claude helps you think through trade-offs. This back-and-forth refines both the plan and your own thinking. The instructions apply to every chat in that Project, so you only describe the kind of conversational partner you need for career decisions once.

Research your target roles and companies

Use Web Search when you need quick, specific answers to ground your planning—like details on target companies, recent industry events, or potential skill-building programs. For more in-depth analysis, enable Research from the (+) menu in the chat bar. Rather than piecing together information yourself, Research searches across your tools and the web to deliver a thorough report with source citations.

6. Ready to try for yourself?

Work with Claude to discover how to navigate your ideal career path and create a plan tailored to your experience and goals.