Loading

Plan your syllabus

Attach your syllabus and Claude shows which weeks are locked by real prerequisites and which you're free to rearrange — right in chat as you work through the order.

10 minEducationClaude
Loading

1. Describe the task

You know every topic in the course. What's harder to see is which weeks are in that order because they have to be, and which are there because that's where you or the textbook put them. Working as a list, those look the same.

You ask Claude about the order, and the graph appears as part of its answer. It shows which weeks are locked by real prerequisites and which are there by habit — so you can see where you have room to rearrange.

Here an econ professor keeps reordering the middle of a fifteen-week intro course. Claude lays out the weeks by tier, tags each one locked, moderate, or flexible, and pulls alternative orderings from Mankiw, Blanchard, and the other standard texts.

I'm building a 15-week Intro to Macro syllabus and I keep second-guessing the order. Can you map out which topics actually depend on which — like, what do they need to get first before the later stuff makes sense? I want to see where I have flexibility and where the sequence is locked. If I click a topic, tell me if there's another common way to order it.

2. Give Claude context

Attach the working syllabus — topic list with week numbers is enough. If you're teaching from a specific book, say which; the alternative-ordering guidance gets sharper.

Required context

The syllabus.

Previous syllabusPDF

3. What Claude creates

Claude draws the course as a graph — locked weeks in one color, movable weeks in another. Click any topic and a panel shows what comes before it, what it unlocks, and how the major textbooks handle that same spot in the sequence. You get a second opinion on each ordering choice.

Claude's response with a dependency map of a 10-week Intro to Macroeconomics syllabus: weeks laid out by tier with arrows between topics like Supply & demand, GDP & national income, Unemployment, Savings & investment, Aggregate demand, Aggregate supply, and AD-AS equilibrium, each tagged locked, moderate, or flexible, with an expanded panel for AD-AS equilibrium listing its prerequisites and how Mankiw and Blanchard sequence it

4. Follow up prompts

Continue the conversation with Claude to refine, expand, or explore further.

Ask Claude to redraw with one thing moved

Try a reorder before you commit to it — name the move, Claude redraws, and anything that loses a prerequisite lights up.

Redraw the map with Money & Banking in Week 4 instead of Week 8. Show me what downstream topics lose a prereq.

Ask Claude to write the revised syllabus from the graph

Claude writes the week-by-week syllabus based on the order you landed on in the graph — with chapter mappings — ready to hand to students.

Write the revised schedule based on the reorder we landed on. Week by week, with chapter mappings.

5. Tricks, tips, and troubleshooting

How you word your prompt shapes what you get

"Which topics depend on which" is the phrasing that gets a graph — you're asking for structure, and a graph shows where the flex is. Works on anything you're sequencing: a training plan, an onboarding path, a reading list where some things build on others.

Check the visual against your own understanding

The locked/flexible tags are Claude's reading of the dependencies — based on standard textbook orderings and prerequisite logic. You know your course. If Claude marked a week "flexible" that you know has a hidden dependency (a concept you build on in discussion, a problem set that assumes it), that's worth catching before you reorder. Where you'd tag it differently is where your course-specific knowledge beats the generic read.

What to do with the visual next

Ask Claude to turn the dependency view into an artifact and share it with students. The map you used to plan is a study map for them. Whether and how you can share it depends on your Claude plan. To reuse this format for next semester's course, ask Claude to turn it into a skill. Or ask for the revised syllabus itself as a document, once the order's settled.

6. Ready to try for yourself?

Try it on the syllabus where the middle keeps moving around — attach it, ask which topics depend on which, and see where you have room to rearrange. Web or desktop at claude.ai.