Loading

PRD from a problem statement

A structured PRD with the open questions flagged.

6 minProductClaude Cowork
Loading

Set up

Try a plugin

The Product Management plugin ships with /write-spec and other spec-writing skills as a starting point, already structured to interview you on the problem and produce a sectioned PRD. If your admin manages plugins and it's not available yet, skip this step. The prompt below works without it.

Product ManagementSkills to write specs, synthesize research, run competitive analysis, and keep the roadmap honest
Add
/write-specInterview the PM on a problem statement and draft a structured PRD
Open in Cowork

Connect your tools

Claude Cowork is more powerful when it works directly with your systems. You control permissions and access. Learn about tool access.

Navigate to Customize → Connectors in Cowork to set up.

Set your working folder

Drag the files you'll use (your org's PRD template, a recent PRD you like the depth of, any research notes on the problem) into one folder on your machine, then point Cowork at it. Cowork reads from it and writes the new PRD back to it.

Product / prds
prd-template.docxJan 5, 202614 KB
PRD-bulk-export.docxMar 20, 202638 KB
saved-views-research-notes.mdOptionalApr 14, 202622 KB
In Cowork’s chat bar:Product / prds

The prompt

Copy this into Claude Cowork

Write a PRD for the saved-views problem. Interview me first about the problem, who hits it, the constraints, and how we'd measure success. Then draft it in prd-template.docx, call out the goals and non-goals, match the depth of PRD-bulk-export.docx, and flag every open question for design review.

Product / prds

Why this works

Prompt

Ask to be interviewed. "Interview me first" turns a blank-page problem into a guided conversation; Cowork pulls the problem, users, constraints, and metrics out of your head before it writes a word of the spec.

Source

Point at your template. Naming prd-template.docx sends the draft into your section order and depth, so the output reads like one of yours and not a generic spec.

Prompt

List what's in and out of scope. Calling out goals and non-goals keeps scope honest; the things you decided not to do are as load-bearing in review as the things you did.

Source

Show it what good looks like. Pointing at PRD-bulk-export.docx hands Cowork your quality bar; it matches the structure and depth of a PRD you already trust instead of guessing at both.

Prompt

Give open questions a named owner. "For design review" means each unresolved item gets a clear next owner instead of sitting in a list nobody picks up.

Get a better draft

What Cowork gives you back is mostly determined by what you put in. A real template, one PRD you like, and honest interview answers move the draft further than any rewording of the prompt, so invest there first.

Practice

Ask it to flag uncertainty. Add "flag anything you're not confident about" so you know where to look first when you review the draft.

Practice

Check the goals and open questions before it goes to review. Read the draft's goals and non-goals against what you said in the interview, and confirm every flagged open question is one you actually left open. Cowork fills gaps with reasonable guesses, and unchecked guesses are what design review catches. Fix what you didn't decide, then send it.

Going forward