Loading

Preclinical study analysis

Build study reports by connecting to research platforms and compiling data across experiments.

10 minClaude
Loading

1. Describe the task

Claude connects directly to research platforms like Benchling, allowing you to query complex experimental data as naturally as asking a colleague. It retrieves data from multiple notebook entries and sources, synthesizes comparisons, and creates polished reports, saving hours of tedious compilation work.

Start by telling Claude what studies you need to compare and what you want to understand about them.

Summarize the study designs for ST042 and ST043 and how they're different, including a table indicating key differences. Link all my notebook entries and sources.

2. Give Claude context

To enable this workflow, you'll need Claude connected to your research data management system, like Benchling or other platforms.

Required context

To pull data directly from your Benchling workspace, use the Benchling connector. Benchling is a remote connector, so it works in Claude on the web. Connect it from Customize → Connectors and sign in with your Benchling account.

After connecting, Claude will be able to access your electronic lab notebooks, experimental protocols, and study data.

3. What Claude creates

Claude connects to Benchling's agents to retrieve your study data, then synthesizes a comprehensive summary with key differences highlighted.

Perfect! The research is complete. Here's a comprehensive summary of studies ST042 and ST043:

Study Overview

Both ST042 and ST043 are preclinical validation studies evaluating the same LNP003-L006 therapeutic formulation for hepatic phosphoglycerate mutase (PGM) protein restoration. They were run in parallel with identical test articles and analytical methods but used different animal models and dose ranges.

ST042: Restoring PGM Levels with LNP003

  • Study ID: bfi_ZWJIMRJbt
  • Duration: February 12, 2024 - March 6, 2025
  • Animal Model: Apolipoprotein E knockout (Apoe−/−) mice (n=14)
  • Study Context: Disease model for atherosclerosis/cardiovascular applications
  • Principal Investigator: Cecilia Cheng

ST043: Efficacy of PGM

  • Study ID: bfi_1cQtyNuu
  • Duration: January 8, 2024 - March 7, 2025
  • Animal Model: C57BL/6 wild-type mice (n=12)
  • Study Context: Standard efficacy assessment for baseline therapeutic evaluation
  • Principal Investigator: Cecilia Cheng

Key Differences Table

How They Differ

1. Animal Models

ST042 used a disease model (Apoe−/− mice) with validated amyloid pathology to assess efficacy in a context relevant to atherosclerosis and cardiovascular translational applications. ST043 used standard wild-type mice to establish baseline therapeutic efficacy without disease confounders.

2. Dosing Strategy

ST043 explored higher dose ranges (0.75-1.5 mg/kg) compared to ST042 (0.5-1.0 mg/kg), providing dose-response data across an expanded therapeutic window.

3. Tissue Collection Scope

ST042 had more comprehensive tissue collection (64 samples from liver, blood, and spleen), while ST043 had focused collection (14 samples) with enhanced brain tissue analysis for potential neurological applications.

4. Strategic Purpose

ST042 validated efficacy in a disease-relevant model, while ST043 provided clean therapeutic signal data for establishing the baseline therapeutic window.

Shared Elements

Both studies used:

  • Identical LNP003-L006 formulation (bfi_nQkcz2Zb2)
  • Same analytical methods (HPLC, ELISA, histology)
  • Oral administration based on body weight
  • Three-group design (control, low dose, high dose)
  • Same sampling timepoints (D2 T0 and D7)

Key Documentation

ST042 Notebook Entries

  • EXP25000831 - Primary study report
  • EXP25000829 - IND application report
  • EXP24000468 - HPLC analytical protocol

ST043 Notebook Entries

  • EXP24000469 - HPLC analytical protocol

Cross-Study Documentation

  • Comparative analysis template for ST041, ST042, and ST043

Conclusion

These complementary studies demonstrate that LNP003-L006 effectively restores hepatic PGM protein levels in both wild-type and disease models, with robust dose-dependent efficacy. ST042's 3.5-fold increase in protein levels between dose groups and peak response of 511 µg/mL validates therapeutic potential in a disease-relevant context, while ST043 confirms activity across higher dose ranges in standard models.

4. Follow up prompts

Continue the conversation with Claude to refine, expand, or explore further.

Generate regulatory documentation

After reviewing the study comparison, ask Claude to create a polished report.

From these results, generate a Study Report that I can include in my regulatory submission.

5. Tricks, tips, and troubleshooting

Connects directly to your source data

When you ask Claude to "link all my notebook entries," it queries Benchling's database and retrieves actual entry IDs with clickable links. This maintains full traceability back to raw experimental data, which is essential for regulatory compliance and internal validation.

Claude provides Benchling notebook URLs (like benchling.com/entry/bfi_ZWJIMRJbt) so you can click through to review the original experiment protocols, attachments, results, and visualizations. This gives you full context beyond what appears in the summary.

6. Ready to try for yourself?

What used to take days of compiling and validating across tools now happens in minutes. Connect Claude to your research platform and start querying your experimental data like you'd ask a colleague—with full traceability and regulatory-ready outputs.