Loading

Prep scattered documents for a compliance audit

Turn a folder of scattered policy documents, contracts, and records into an organized, clearly named collection ready for regulatory review.

15 minLegalClaude Cowork
Loading

1. Describe the task

In the desktop app, Claude can process an entire folder of audit documents at once: policies, procedures, contracts, evidence, scans. It reads each file to understand what it is, so there's no renaming or sorting beforehand.

Your prompt just needs the audit framework and scope. Claude categorizes everything, renames files to match, and flags gaps in your documentation while you move on to something else.

I have 100+ documents for our upcoming SOC 2 audit in this folder. Right now they're scattered with names like "policy_v2_final.docx" and "scan0042.pdf". I need to organize them before the auditors arrive:

  • Rename files with clear titles showing document type, effective date, and which control area they cover
  • Group by control category (Access Control, Change Management, Incident Response, etc.)
  • Flag any control areas where we seem to have gaps in documentation

Our audit scope covers security, availability, and confidentiality. The audit period is January through December 2024.

2. Give Claude context

In Claude Desktop, Claude can work directly with your local files. Point it at your audit folder and it can read everything inside, including PDFs, Word docs, spreadsheets, and scans.

What to expect: After your initial prompt, Claude may ask you questions about your audit scope and requirements, then list its steps and mark each one done as it works. Your answers help it work more independently and produce results closer to finished. To review the approach first, ask Claude in your prompt to share its plan and wait for your OK.

Required context

To get started:

  • Download Claude Desktop and start a new task
  • In the Claude desktop app, give Claude access to the folder containing your audit documents, or use the + button to add individual files
  • Include your audit scope or control framework so Claude can categorize documents against it

3. What Claude creates

Claude reviews the entire document folder, produces a rename mapping organized by control area, identifies coverage, and flags potential gaps.

I've reviewed all 156 documents in your audit folder. Here's what I found:

Document Inventory

  • Policies: 24 documents
  • Procedures: 31 documents
  • Contracts and agreements: 18 documents
  • Evidence and logs: 67 documents
  • Training records: 16 documents

Coverage by Control Area

Well covered: Access Control (28), Change Management (22), Vendor Management (18)

May need attention: Incident Response (8), Data Backup & Recovery (6)

Gaps Identified

  • Incident Response: No evidence of testing or tabletop exercises
  • Backup & Recovery: No restoration test evidence
  • Business Continuity: Not in inventory

Want me to proceed with the reorganization?

4. Follow up prompts

Continue the conversation with Claude to refine, expand, or explore further.

Create the control matrix as a spreadsheet

Claude can write files directly to your folder. Instead of copying output from the conversation, have it create the matrix as an Excel file you can share with auditors.

"Create a spreadsheet in this folder mapping each SOC 2 control to the documents that support it. Include columns for control ID, description, evidence documents, and coverage status."

Pull evidence from your ticketing system

Use Claude in Chrome for web-based tools. If your change management or incident response evidence lives in Jira, ServiceNow, or another web tool, Claude can read it directly from the browser.

"I have Jira open with our change management tickets. Pull the last 6 months of change requests and create a summary document showing we follow our change management procedure."

Generate policy summaries for the walkthrough

Create a reference doc for your audit conversations. Claude reads each policy and writes a cheat sheet you can use when auditors ask questions.

"Read our policies folder and create a one-page reference doc. For each policy: what it covers, last updated date, and the 2-3 key requirements I should be able to explain."

5. Tricks, tips, and troubleshooting

Point Claude at the mess, not just the polished files

If you have a "to be organized" folder with random scans and downloads, that's exactly where to start. Claude can make sense of poorly named files from their content.

Use your existing framework as a guide

If you have a control matrix, audit checklist, or framework mapping, include it in the folder. Claude uses it to categorize documents more accurately.

6. Ready to try for yourself?

Give Claude folder access and get organized documentation, identified gaps, and a clear picture of your audit readiness.