Loading

Prepare and plan from your calendar

Claude in Chrome reads your calendar, pulls context from email threads, flags which meetings need prep, and books rooms for the ones missing them. Run it every evening and start each day knowing what's coming.

10 minClaude in Chrome
Prepare and plan from your calendar result

1. Describe the task

Claude in Chrome lets Claude interact directly with web pages—reading content, clicking, typing, and navigating sites on your behalf. For calendar prep, this means Claude can open your Google Calendar, check each meeting's attendee list, switch to Gmail to search for relevant threads with those people, and even book conference rooms.

Point Claude at your Google Calendar and tell it what to look for. It handles the cross-referencing between calendar and email, surfaces what needs your attention, and can fix the gaps.

Look at my calendar and help me get ready for tomorrow.

For each meeting:

  • Tell me if it's internal or external (check the attendee domains)
  • Find any recent email threads with those attendees about this topic
  • Flag if the meeting is missing a room (for in-person) or a video link (for remote). If it is, assign one to the meeting.
  • For external meetings, note anything I should review beforehand, like relevant docs attached to the meeting or related emails.

Give me a quick prep summary for the day, finding what needs my attention before I show up.

2. Give Claude context

Claude reads your calendar and email directly in Chrome. It cross-references attendees, threads, and meeting details to build context.

Required context

Required: Open Google Calendar showing tomorrow's date and Gmail in another tab. Claude navigates between them to gather context for each meeting. Make sure you're logged into both.

3. What Claude creates

Claude reviews each meeting and gives you a prep summary organized by what needs attention.

Tomorrow: Wednesday, December 18

You have 7 meetings. Here's what I found:

Needs Prep (External Meetings)

MeetingTimeContext
Acme Corp quarterly review10:00 AMExternal (3 attendees from @acme.com). Found email thread from Dec 12 where they asked about API rate limits—might come up. No room booked.
Vendor intro - DataFlow2:00 PMExternal (new contact). They sent a capabilities deck on Dec 15 you haven't opened. Zoom link is in the invite.

Missing Logistics

MeetingIssueSuggested Fix
Acme Corp quarterly reviewNo roomBook Sequoia (seats 6) — available
Team planning syncNo roomBook Birch (seats 8) — available
Design reviewNo video linkFound Meet link in thread with Sarah—add to invite?

Ready to Go (No Action Needed)

  • Standup — 9:00 AM, has Zoom link, recurring
  • Marcus 1:1 — 11:30 AM, internal, has room (Aspen)
  • End of day sync — 4:30 PM, internal, has Meet link

Quick Prep Summary

  1. Review the API rate limits thread before Acme call (I can pull the key points if helpful)
  2. Open the DataFlow deck before the 2pm—it's 12 slides
  3. Book rooms for Acme and Team planning
  4. Add Meet link to Design review

Want me to book those rooms and add the video link now?

4. Follow up prompts

Continue the conversation with Claude to refine, expand, or explore further.

Fix the logistics

Claude can book rooms and add links directly to calendar events. Once you've reviewed what needs fixing, approve the changes.

Yes, book those rooms and add the Meet link. Use a room on the 6th floor if available—that's where I sit.

Get deeper prep for the external meeting

For important calls, Claude can summarize recent correspondence with those contacts. This surfaces what's been discussed and what might come up.

For the Acme meeting, can you summarize the last few email threads I've had with them? I want to know what's been discussed recently and what they might bring up.

Make this a nightly routine

Claude can run tasks on a schedule. Save this as a skill, and schedule the prompt from step 1 for every evening so you start each morning with prep done. The first tip below shows how.

Can you save this as a skill? Call it "prep-tomorrow" and have it review my calendar, flag external meetings, and check for missing rooms or links.

5. Tricks, tips, and troubleshooting

Save and automate your workflow as a skill

Ask Claude to save a successful prompt as a skill. Trigger the workflow by typing "/" and selecting it.

To run it on a schedule, open Claude Desktop and set up a scheduled task with the prompt from step 1, plus a line asking Claude to use Claude in Chrome. Set the task to require your computer. It works only while your computer is awake, with Claude Desktop and Chrome open.

If you still have the classic side panel, click the shortcut icon below a successful prompt to save it as a shortcut instead, which you can also schedule.

Whether Claude asks for permission before visiting new sites depends on your permission mode. You can grant site-level permissions for websites you trust, allowing Claude to work without repeated approvals on those specific domains.

Permissions before taking actions

Whether Claude asks for approval before clicking "send," "publish," "post," "submit," or similar action buttons depends on your request and your permission mode. These actions include sending emails, posting to social media, submitting forms, or messaging others on your behalf. To review them first, say so in your prompt and consider switching to Manually approve (Ask before acting in the classic side panel).

6. Ready to try for yourself?

Install the Claude in Chrome extension and watch Claude scan tomorrow's meetings, find what you need to know, and fix what's missing—prep done before tomorrow arrives.

Try in Claude