Loading

Prepare for sales deals

Pull relevant CRM data, like details on comparable opportunities, to prepare for upcoming sales conversations.

15 minSalesClaude

1. Describe the task

Instead of manually searching through your CRM to remember similar deals, Claude analyzes comparable opportunities in seconds and shows you the patterns that matter for your current conversation.

Tell Claude about the deal you're working on and what you want to understand from similar opportunities.

I'm working on a healthcare deal - mid-market, around 180 employees, about $60K. They're interested in our patient engagement platform but worried about integration into their current system and how long implementation takes.

Can you pull similar healthcare deals we've closed in the last year or two? I want to see what these typically look like - how long they take, what we usually close at and typical issues that come up. If there are reps who've done deals like this, I should probably talk to them.

Create an artifact I can scan before my next call to feel the most prepared. This artifact should follow top-tier design standards. Create an industry-leading MedTech company meets top creative agency aesthetic.

2. Give Claude context

Claude needs access to your CRM to find and analyze comparable opportunities so you understand what's worked in similar situations.

Required context

Connect your CRM, like HubSpot or Salesforce, so Claude can search opportunities and pull deal data.

3. What Claude creates

Claude searches your CRM for comparable deals, identifies patterns in wins vs. losses, and creates a deal preparation artifact with the key insights and data points that help you go into the conversation prepared.

I found 9 comparable healthcare deals ($45K-$95K, 150-250 employees) closed in the last 18 months. 6 won, 3 lost. Creating your prep artifact now.

View your deal prep artifact

Key patterns:

  • Wins: Average 87-day cycle, 12% average discount, all included professional services in Year 1
  • Losses: Longer cycles (110+ days), price was primary objection in notes, two lost to competitor after extended evaluation
  • Integration concerns: Showed up in 7 of 9 deals. Reps Sarah Chen and Marcus Rodriguez both closed deals with Epic integration concerns—they're good people to talk to
  • Cycle velocity: Deals that moved to contract within 90 days had 75% win rate vs. 33% for longer cycles

The brief includes deal-by-deal breakdown, rep names for the wins you can learn from, and specific notes excerpts showing how integration and timeline concerns surfaced.

4. Follow up prompts

Continue the conversation with Claude to refine, expand, or explore further.

Pull specific deal details

Dive deeper into a similar, relevant opportunity.

The Meridian Health deal looks most similar to what I'm working on. Pull the full details from my CRM—all the notes, timeline of activities, who was involved, how the deal progressed through stages, and final contract terms. I want to understand that deal thoroughly since it's the closest match.

Create talking points

Turn your deal intelligence into actual conversation prep

Based on the patterns from similar healthcare deals, create 5-6 talking points I can use in my next call. Focus on approaches that worked in comparable wins. Make these conversational—how I'd actually say them, not formal scripts.

Conduct further research

Research your competitor and create head-to-head comparison guidance that shows where you win on what matters to this buyer.

They're evaluating us against [Competitor B]. Search the web to research their current positioning and messaging, then create a comparison doc: where we genuinely win for this buyer's priorities, how to differentiate without attacking, and specific language for handling "how are you different from them?" questions.

5. Tricks, tips, and troubleshooting

Connect other tools for more context

Your CRM captures structured data (deal size, stage, close date), but sources like your email or Slack contain more informal thinking and notes. Connect more tools so Claude can find and synthesize structured and unstructured intelligence.

Create a skill to package this workflow

Streamline your sales preparation by transforming this workflow into a Skill. Simply instruct Claude to create a skill based on your preferred process, including how you want to pull, analyze and format data. From there, each time you request a sales prep artifact, Claude will automatically conduct the research and analysis using new data.

Sets the quality bar with design language

The prompt includes specific markers like "top-tier design" and "industry-leading aesthetic." These cues push Claude toward stronger execution rather than its default output.

6. Ready to try for yourself?

Connect Claude to your CRM to pull comparable deals in seconds, understand what worked, and walk into sales conversations with context about what matters for this situation.