1. Describe the task
In Cowork, Claude works across your local files and browser in a single session. It reads your vendor tracker, contract templates, and vendor documents from a folder, then fills intake forms in your procurement portal through Claude in Chrome.
In your prompt, describe the end state you want. Claude plans the onboarding steps from there, and when parts of the workflow are independent, it runs them in parallel.
I need to onboard several vendors. Their documents spread across my desktop.
For each new vendor:
- Create an NDAs and MSAs from the templates
- Fill out an onboarding form
- Afterwards, add all information to the vendor tracker spreadsheet
Organize all the new documents on my desktop.
2. Give Claude context
Cowork(opens in new tab) is a workspace in Claude, available in the Claude Desktop(opens in new tab) app and — with remote sessions (check availability for your plan(opens in new tab)) — on web and mobile. When you start a task from the Claude Desktop app, Claude reaches your local files through the app while it's open, and the files it uses are processed on Anthropic's servers. You don't need to copy and paste anything into the conversation. For browser work like filling portal forms, it uses Claude in Chrome(opens in new tab).
What to expect: After your initial prompt in Cowork, Claude may ask you questions about how to handle the batch, then build a plan you can review in the sidebar. This front-loading helps it run end-to-end with fewer interruptions.
Required context
To get started:
- Download Claude Desktop(opens in new tab) and start a Cowork session
- Select Work in a folder in the chat bar and choose the folder with your vendor tracker, contract templates, and vendor details
- Install Claude in Chrome(opens in new tab) and turn on the Claude in Chrome connector (Settings > Connectors), then log into your procurement portal
3. What Claude creates
Claude works through each step, moving between your local files and your browser to complete the full onboarding. Using the Claude in Chrome connector, Claude opens your procurement portal in a new browser tab and fills out intake forms directly, while reading vendor details and generating contracts from the files in your folder.
I'll work through the onboarding in three parts — updating your spreadsheet, completing the portal form, and generating the MSA.
1. Vendor Tracker Updated
I've added Meridian Solutions to your vendor tracker:
- Vendor Name: Meridian Solutions
- Primary Contact: David Chen
- Service Category: IT Consulting
- Annual Value: $150,000
- Status: Pending MSA
2. Procurement Portal Form
I've completed the vendor intake form in your Chrome tab. The form is ready for you to review and submit.
3. Master Service Agreement Generated
I've created the MSA from your template and saved it to your Documents folder.
I'll now continue with the remaining vendors…
4. Follow up prompts
Continue the conversation with Claude to refine, expand, or explore further.
Generate additional documents
Create more contracts from your templates. NDAs, SOWs, or other vendor documents using the same vendor details.
"Also generate an NDA from our template at ~/Documents/Templates/NDA-Template.docx and save it in the same folder as the MSA."
Organize vendor files
Create a vendor folder with everything in one place. Move or copy all onboarding documents to a dedicated folder.
"Create a folder called Meridian-Solutions in ~/Documents/Vendors and move the MSA there. Also save a copy of their contact details as a text file."
5. Tricks, tips, and troubleshooting
Subagents can handle independent tasks at the same time
Updating the vendor tracker and generating the contract don't depend on each other — so you can ask Claude to spin up subagents and run them in parallel.
Turn on the Claude in Chrome connector before starting
Install Claude in Chrome and enable it under Settings > Connectors, then select it from the Connectors menu in your Cowork session. Log into your procurement portal before you start — Claude works within your authenticated session.
The progress panel shows what Claude is working on
Cowork displays which files Claude is reading and what it's doing at each step. If something looks off, you can steer the work in progress.
6. Ready to try for yourself?
Use Cowork to handle vendor onboarding in one session — updating your tracker, generating contracts, and filling portal forms.