Loading

Pull metrics from analytics dashboards

Claude in Chrome can navigate your analytics dashboards, extract the numbers you need, and compile them into a summary. No exports, no tab-switching, no manual copying.

10 minProductClaude in Chrome

1. Describe the task

Claude navigates your analytics dashboards—Amplitude, Mixpanel, or other tools—and extracts the metrics you specify. It reads the same reports you would, pulls the numbers, and compiles them into a summary you can paste into a team update or Slack.

Specify which metrics matter and from which tools. Claude handles the navigation and extraction.

Pull my weekly metrics from both my Amplitude and Mixpanel open tabs.

From Amplitude:

  • Weekly active users (WAU) — past 4 weeks
  • New user signups — this week vs. last week
  • Retention (Day 1, Day 7, Day 30) — for the cohort from 30 days ago

From Mixpanel:

  • Feature adoption rate for new dashboard (% of WAU who used it)
  • Conversion rate through onboarding flow
  • Top 5 events by volume this week

Output: Format as a summary I can paste into our weekly product update.

2. Give Claude context

Claude uses browser use to navigate your analytics tools through your existing browser sessions. If you're logged into Amplitude and Mixpanel, Claude can access the same dashboards and reports you see—no API keys or integrations to configure.

Required context

Log into your analytics tools in Chrome before starting. Claude navigates to the dashboards and reports using your sessions.

3. What Claude creates

Claude compiles metrics from both tools into a single summary.

Weekly Product Metrics Summary

User Growth

Source: Amplitude

WeekWAUChange
4 weeks ago24,312—
3 weeks ago25,891+6.5%
2 weeks ago26,455+2.2%
This week27,102+2.4%

Key Stats:

  • New signups: 1,847 this week vs 1,623 last week (+13.8%)
  • Retention (30-day-old cohort): Day 1: 68% → Day 7: 41% → Day 30: 23%

Feature Engagement

Source: Mixpanel

  • New dashboard adoption: 34% of WAU (up from 28% last week)
  • Onboarding conversion: 71% complete the full flow

Top Events This Week:

EventCount
Dashboard viewed45,221
Report exported12,847
Filter applied11,293
Team member invited4,891
Integration connected3,442

Summary for Your Update

WAU grew 11.5% over the past month to 27.1K. New signups are up 14% week-over-week. The new dashboard is seeing solid adoption at 34% of active users. Retention remains steady with 23% of users still active at Day 30.

4. Follow up prompts

Continue the conversation with Claude to refine, expand, or explore further.

Dig into a specific metric

Have Claude investigate before you share the report and get more detail when something looks off.

The onboarding conversion dropped from 78% last week. Can you go into Mixpanel and show me where in the flow people are dropping off? I need to understand this before the meeting.

Share the output in a different channel

Once your summary is ready, have Claude format it and post it directly to your team channel.

This looks good. Can you turn it into a few bullet points and post it to #product-weekly in Slack? Just the highlights and anything that changed significantly.

Add another data source

Pull in another data source without starting over. Claude can look in a new tab and add to your summary.

Can you also pull our revenue metrics from Stripe? I need MRR, new subscriptions this week, and churn rate. Add them to the summary.

5. Tricks, tips, and troubleshooting

Schedule weekly metrics pulls

Click the clock icon in the extension panel to schedule this workflow. Set it to run Monday morning and Claude will have your metrics summary ready before your weekly product sync. No more scrambling to pull numbers before the meeting.

Drag all your analytics tabs into one group

For multi-tool metrics, drag Amplitude, Mixpanel, and any other dashboards into Claude's tab group. You'll see a green banner confirming Claude can access all of them. Now Claude reads across every tool simultaneously—no manual switching.

Save your workflow as a shortcut

Once you have a metrics pull that covers what you need, save it as a shortcut by clicking on the shortcut icon below a successful prompt. You can also set a schedule for when you want the workflow to run next. Alternatively, manually trigger the workflow, by typing "/" and selecting the shortcut.

Grant permission to your analytics platforms

If Claude asks for permission on every dashboard page, go to Settings → Permissions and enable "Always allow actions on this site" for Amplitude, Mixpanel, and other trusted work tools. Persistent access speeds up multi-page navigation significantly.

6. Ready to try for yourself?

Claude in Chrome is available to all paid plan users. Install the extension, log into your analytics tools, and describe the metrics you need. Claude navigates the dashboards and compiles a summary ready to paste into your team update.

Try in Claude