Loading

Quickly prep for your week

Prepare and prioritize for your upcoming week through connecting your calendar and mail platforms.

15 minClaude
Quickly prep for your week result

1. Describe the task

Planning your week typically means opening your calendar, scanning your inbox, maybe checking a few documents—then trying to mentally synthesize which meetings need prep, what's urgent, and how to distribute your time. Claude can read through your calendar and inbox simultaneously, identify connections you'd miss while context-switching between tools, and create a structured overview showing what needs attention and when you actually have time to handle it.

To start, tell Claude which dates to analyze, where to search, and what format to use for the output document.

Help me plan my upcoming week: October 21-25.

Using my M365 connector look at my Outlook calendar and find all meetings that need prep, or where I'm making decisions. Show me where I'm overbooked, where I have real focus time, and any scheduling problems I need to fix now.

From my Outlook inbox, summarize any weekend emails I need to handle, any threads from last week that become urgent this week if ignored, and anyone blocked waiting for my response.

Create an overview document of my must-dos, daily structure, preparation I still need to do, blocks of time I need for deep work, and email triage of high-priority vs can-wait.

2. Give Claude context

To help Claude analyze your week effectively, give Claude access to your workspaces. Use the Microsoft 365 connector to give Claude access to your Outlook calendar, email, SharePoint documents, OneDrive files, and Teams conversations.

Required context

In Settings > Connectors, you'll find the Microsoft 365 connector.

Claude can then search across your connected tools simultaneously—identifying which meetings need prep, what's urgent in your inbox, and how your schedule and communications relate to each other.

3. What Claude creates

Claude reads your sources simultaneously, analyzing what matters, and showing you how to prepare for the week ahead.

Done! I've searched your calendar and found 10 events through October 21-25:

Monday 10/21:

  • Engineering Sync - 10:00 AM to 10:30 AM (30 minutes)
    • Notes: No prep needed
  • Marketing Planning - 2:00 PM to 3:00 PM (60 minutes)

Tuesday 10/22:

  • Product Strategy - 11:00 AM to 12:30 PM (90 minutes)
    • Notes: Q4 resource allocation, 12-page pre-read unread
  • VP Check-in - 3:00 PM to 3:30 PM (30 minutes)

Wednesday 10/23:

  • Board Meeting - 9:00 AM to 11:00 AM (2 hours)
    • Notes: Presenting budget section
  • Customer Success - 1:00 PM to 1:45 PM (45 minutes)
    • Notes: Can reschedule if needed

Thursday 10/24:

  • Design Review - 10:00 AM to 10:30 AM (30 minutes)
  • Finance Sync - 3:00 PM to 3:30 PM (30 minutes)

Friday 10/25:

  • Retro + One-on-ones - 9:00 AM to 1:00 PM (4 hours)

Calendar shows 65% booked. Reality: 85% with prep time. Monday 11 AM-12:30 PM is your only 90-minute focus block before Wednesday's board meeting.

Your Emails:

Found 15 emails requiring action:

  • Urgent (respond today): Sarah Chen: budget data - sent Fri 4:47 PM, 2 follow-ups, blocking Q4 forecast, Legal: contract signature - Tuesday deadline, IT: software access - 2 weeks old, likely blocking someone
  • High priority (this week): Engineering roadmap comments - Tuesday meeting agenda depends on this, CFO Q3 numbers - needs tonight for Wed board presentation, Design team: rebrand timeline - before Thu meeting, Customer Success: expansion deal - time-sensitive
  • Medium priority (batch Thursday): 8 threads - industry updates, partnership intros

3 threads become urgent by Wednesday if you don't handle them Monday.

Week Analysis:

Critical gap: Board presentation Wed 9 AM, zero prep time Tuesday. Board deck (47 slides) sent Friday evening, unreviewed.

Fix this: Block Tuesday 7-9 PM for review, OR arrive Wed 7 AM. Don't wing it.

Thursday is your only real focus day: 4+ hours unstructured time. First substantial block all week. Protect this for Q4 plan draft and batch email processing.

Action Items Right Now:

  1. Block Tuesday 7-9 PM or Wed 7 AM for board prep
  2. Respond to Sarah Chen
  3. Open Marcus's product strategy doc
  4. Protect Thursday from new meetings

View your formatted document

4. Follow up prompts

Continue the conversation with Claude to refine, expand, or explore further.

Draft out urgent responses

Ask Claude to write replies based on dashboard triage. Claude can identify urgent emails and draft replies based on the email thread and relevant documents. You can then easily copy these drafts to your inbox. Specify which emails to respond to and what each response should accomplish.

Draft three email responses: Reply to Finance (confirm I'll send the Q3 budget variance data by end of day Tuesday, apologize for delay). Reply to Legal (confirm vendor agreement will be signed and returned by Tuesday 3 PM). Reply to IT (approve contractor access request for the staging environment, apologize for 4-day response delay).

Create meeting prep materials

After seeing which meetings need prep, Claude can search email threads, SharePoint documents, and OneDrive files to gather relevant background. It pulls context from where your work actually lives rather than you hunting through each system.

For my Wednesday board meeting, search my emails and documents for budget discussions, Q3 performance data, and board questions sent ahead. Create a one-page brief: decisions they expect, questions raised in advance, key numbers needed, topics requiring more input.

Adjust the output to your needs

Claude can quickly restructure the format of your document. If you want it more compact, more detailed, or different styling, Claude adjusts to match how you actually work.

Refine the output to have tighter spacing so more content fits on one page. Change the font and use Arial instead of Times New Roman. For each meeting, add who's attending and their email address.

5. Tricks, tips, and troubleshooting

Use your organization's search project for company-wide information

When you connect tools like calendar and email individually, Claude searches what your account can access in those tools. To search across your organization's tools in one place (team documents in SharePoint, company-wide Slack channels, other people's shared files), look for a project in your sidebar named "Ask [Your Company Name]". This is a separate project your admin sets up that connects to company-wide sources. When you use that project, Claude searches across the tools connected to it: shared documents, team channels, company knowledge bases. Results follow your own permissions in each tool. The exception is a custom connector set up with a shared credential, such as an API key, where everyone sees what that credential can access.

Be specific about timeframes and priorities

Claude searches more effectively when you provide clear parameters. "Plan my week" searches all meetings and emails. "Plan my week, focusing on client meetings and budget proposal items" tells Claude exactly which calendar entries and email threads to prioritize.

Create a variety of outputs.

Beyond creating a Word document, Claude can save your weekly plan as a spreadsheet, add it to your Notion workspace, or send it as a Slack message to yourself. The file is convenient for reference, but if you want your plan living in the tools you use daily, enable those connectors and ask Claude to output there instead.

Turn this workflow into a Skill

Once you've refined this workflow, create and save it as a Skill so Claude can automatically complete the task in any chat. Skills teach Claude how to complete a task the same way you do, searching through the right sources, including the right information and styling, and saving it in the correct format. Learn more about how to create a custom skill using Claude.

6. Ready to try for yourself?

Connect Claude to your Microsoft 365 workspaces and prepare for the week ahead. Claude can search your calendar, email and other tools to show what needs attention and when you have time to handle it.