Loading

Reconcile and draft the journal entries

Intercompany breaks sorted, JEs drafted with memo and support.

10 minFinanceClaude Cowork
Loading

Set up

Try a plugin

The Finance plugin ships with /journal-entry and seven other close-week skills as a starting point, it already knows how to match across ledgers and structure a JE. If your admin manages plugins and it's not available yet, skip this step. The prompt below works without it.

FinanceStreamline finance and accounting workflows, from journal entries and reconciliation to financial statements and variance analysis. Speed up audit prep, month-end close, and keeping your books clean.
Add
/journal-entryPrepare journal entries with proper debits, credits, and supporting documentation for month-end close.
Open in Cowork
/variance-analysisDecompose financial variances into drivers with narrative explanations and waterfall analysis.
Open in Cowork

Connect your tools

Claude Cowork is more powerful when it works directly with your systems. You control permissions and access. Learn about tool access.

Navigate to Customize → Connectors in Cowork to set up.

NetSuite
Pull GL detail and intercompany subledgers directly from the system of record.
Connect
Microsoft 365
Build the recon workbook in Excel with working formulas, tie-outs, and a JE upload tab.
Connect
Google DriveOptional
Read the FX rate sheet and prior-period recon from the shared close folder.
Connect

Set your working folder

Drag the files you'll use (both entity exports, the FX rate sheet, your JE template, last month's recon) into one folder and point Cowork at it. Cowork reads from it and writes the matched workbook and JE draft back to it. Create a Cowork project from your intercompany folder so the FX policy, materiality threshold, and JE template stay attached every close.

FY26-Close / Intercompany / March
subledger-US-mar.xlsxApr 2, 2026312 KB
subledger-EMEA-mar.xlsxApr 2, 2026288 KB
fx-rates-mar-2026.xlsxMar 31, 20269 KB
JE-template.xlsxJan 8, 202614 KB
In Cowork’s chat bar:FY26-Close / Intercompany / March

The prompt

Copy this into Claude Cowork

Reconcile the March intercompany balances across both subledgers. Normalize FX to USD at the month-end rate, fuzzy-match by amount and reference, and sort the differences into timing, rounding, and true breaks. For every true break, draft the journal entry with Dr/Cr, memo, and support reference, and write the recon workbook to this folder.

FY26-Close / Intercompany / March

Why this works

Prompt

Give it your own categories. "Timing, rounding, true breaks" is your classification, stated once, so the workbook comes back already sorted your way.

Prompt

Specify the matching method. References never line up perfectly across entities; asking for fuzzy match catches the near-misses a VLOOKUP drops.

Prompt

Name every part of the output. Dr/Cr, memo, and support reference means the output is one review away from posting.

Source

Supply the reference data yourself. Cowork reads the month-end rate from the file you trust, not a number it looked up.

Get a better draft

Practice

Add last month's recon. Drop the prior workbook in the folder and Cowork matches your tab structure, column names, and tie-out cells.

Practice

Set the rounding threshold. Add "treat anything under $25 as rounding" so you're not clearing pennies by hand.

Make Cowork work for you

A plugin skill is a starting point. Customize it with your own practices and expertise, or save what you've done as a skill of your own. A few minutes of conversation and it runs with your standards from then on.

Make what we've done in this task so far into a skill, or edit the /journal-entry skill with my feedback.

FY26-Close / Intercompany

Make it repeatable

Run it on a schedule

Intercompany is due the same day every close. Type /schedule in the prompt, or open Scheduled in the Cowork sidebar, and the customized skill runs against the newest exports automatically.

/schedule Every Monday at 9am, if new subledger exports are in FY26-Close/Intercompany, run /journal-entry against them and write the recon workbook and JE draft to that folder.

FY26-Close / Intercompany
Scheduled taskActive
Intercompany recon and JE draft

Runs /journal-entry against the newest subledger exports, sorts breaks, and writes the JE draft to the close folder.

Every Monday at 9:00amOpen in Cowork

Share with your teammates

Your customized /journal-entry now carries your match logic, your FX policy, and your JE template. Share it so every entity controller runs the same recon, same buckets, same memo format.

What changes for close week