Loading

Reconcile transactions across your accounts

Hand Cowork your bank exports and ledger files. It matches transactions across sources, flags discrepancies, and outputs an annotated reconciliation report.

15 minFinanceClaude Cowork
Loading

1. Describe the task

In Cowork, Claude reads your bank statements and chart of accounts from a folder, then cross-references every transaction against the source documents.

Focus your prompt on what you need back: a reconciliation report, correcting journal entries, or both. Claude handles the matching while you work on something else.

I need to reconcile my January 2024 bank statement. I've uploaded my checking account statement export and my current chart of accounts.

Can you analyze the transactions, match them to the right accounts, and flag anything that doesn't line up? If there are discrepancies, I'd love journal entries to fix them.

2. Give Claude context

Cowork is a workspace in Claude, available in the Claude Desktop app and — with remote sessions (check availability for your plan) — on web and mobile. When you start a task from the Claude Desktop app, Claude reaches your local files through the app while it's open, and the files it uses are processed on Anthropic's servers. Claude cross-references transactions across your bank statements and chart of accounts and identifies what's off.

What to expect: After your initial prompt in Cowork, Claude may ask you clarifying questions about your accounts, then build a plan you can review in the sidebar. This helps it reconcile more thoroughly and produce a more complete output.

Required context

To get started:

  • Download Claude Desktop and start a Cowork session
  • Select Work in a folder in the chat bar to give Cowork access to the folder with your financial files, or use the + button to add individual files

3. What Claude creates

Claude analyzes both files, matches transactions to accounts, and surfaces exactly what needs fixing. The response shows the reconciliation logic, specific discrepancies found, and correctly-formatted journal entries ready for review.

Bank Statement Summary

I've analyzed your January 2024 checking account statement:

  • Total transactions: 147
  • Total deposits: $45,230.00
  • Total withdrawals: $38,892.45

Transaction Matching Results

  • 128 matched to existing categories (87%)
  • 13 need new categorization
  • 6 have discrepancies requiring journal entries

Discrepancies Identified

  1. Bank fee not recorded - $35.00
  2. Interest income missing - $12.45
  3. Duplicate payment - $234.00

Journal Entries to Correct

I've prepared 13 journal entries totaling $2,563.23 in adjustments. All entries balance and use your chart of accounts IDs.

4. Follow up prompts

Continue the conversation with Claude to refine, expand, or explore further.

Export journal entries as CSV

Get a CSV file you can import into your accounting system.

"These entries look correct. Please export them as a CSV file I can import."

Create a reconciliation summary

Generate a formal reconciliation report for your records or auditor.

"Create a reconciliation summary document I can save for my January records."

Analyze adjustment patterns

Identify recurring issues in how transactions are recorded so you can fix the root cause.

"Which expense categories needed the most adjustments? Are there patterns I should address in how I record transactions?"

5. Tricks, tips, and troubleshooting

Use the sidebar panels to track progress

The Outputs panel shows files Claude creates, like your journal entries spreadsheet, as they're generated. The Context panel shows which source files Claude is referencing.

Grant folder access for seamless file output

Before starting, point Cowork to the folder where you want the final journal entries saved. Claude can write the reconciliation output directly there.

Let Claude work through multiple months in parallel

If you're catching up on several months of reconciliation, Claude can coordinate parallel workstreams, analyzing January while also working on February.

Start another task while this one runs

Open a new session from the sidebar for other work while Cowork reconciles. You'll see a grey dot in the sidebar when it needs attention.

6. Ready to try for yourself?

Give Cowork your source files and let Claude do the cross-referencing. Review the matches, refine as needed, and export the result when you're ready.