Loading

Renewal risk audit

Every account renewing this quarter, scored on usage, sentiment, and open commitments.

15 minSalesClaude Cowork
Loading

1. Set up

Try a plugin

The Sales plugin ships with /pipeline-review and other account-health skills as a starting point, already structured to score a book of business and flag what's at risk. If your admin manages plugins and it's not available yet, skip this step. The prompt below works without it.

SalesProspect, craft outreach, and build deal strategy faster. Prep for calls, manage your pipeline, and write personalized messaging that moves deals forward.
Add
/pipeline-reviewAnalyze pipeline health — prioritize deals, flag risks, get a weekly action plan.
Open in Cowork
/call-prepPrepare for a sales call with account context, attendee research, and suggested agenda.
Open in Cowork

Connect your tools

Claude Cowork is more powerful when it works directly with your systems. You control permissions and access. Learn about tool access.

Navigate to Customize → Connectors in Cowork to set up.

Salesforce
Pull the renewal book, ARR, owner, and any logged exec commitments straight from CRM.
Connect
Gong
Read the last QBR and recent call sentiment for each account.
Connect
ZendeskOptional
Factor open and recently escalated support tickets into the risk score.
Custom connector

Set your working folder

Drag the files you'll use (a CRM export of the renewal book, a product-usage CSV, last quarter's QBR notes) into one folder and point Cowork at it. Cowork reads from it and writes the risk audit and the artifact link back to it. Create a Cowork project from your renewal folder so your scoring rubric and the exec-commitment tracker stay attached.

Renewals / FY26-Q3
q3-renewal-book.csvApr 27, 202648 KB
usage-90d-by-account.csvApr 27, 2026112 KB
exec-commitments-open.mdApr 20, 20264 KB
In Cowork’s chat bar:Renewals / FY26-Q3

2. The prompt

Copy this into Claude Cowork

Audit my Q3 renewal book. For every account renewing in the next 90 days, score renewal risk red/yellow/green based on product-usage trend, recent sentiment, and open exec commitments. Explain the signal that drove each score, and publish it as an artifact I can share with leadership.

Renewals / FY26-Q3

Why this works

Prompt

Name the inputs to weigh. Usage trend, last sentiment, open commitments are the inputs that actually predict churn; saying so keeps the score explainable.

Prompt

Ask for the reason behind each score. Asking for the reason behind each score so each red includes why it's at risk — something you can act on.

Prompt

Say how you'll share the output. An artifact means leadership opens one link, not last Tuesday's spreadsheet.

Source

Pull from the authoritative source. The renewal date, ARR, and owner come from Salesforce, so the audit and the forecast agree.

Get a better draft

Practice

Add your scoring rubric. Drop your team's red/yellow/green definitions in the project and the scores match how your forecast call already talks.

Practice

Ask for next actions. Add "for every red, suggest the next action and who runs it" so the audit is also the save plan.

3. Make Cowork work for you

A plugin skill is a starting point. Customize it with your own practices and expertise, or save what you've done as a skill of your own. A few minutes of conversation and it runs with your standards from then on.

Make what we've done in this task so far into a skill, or edit the /pipeline-review skill with my feedback.

Renewals

4. Make it repeatable

Share it as an artifact

A spreadsheet is a snapshot. Ask Cowork to publish the audit as an artifact and leadership opens one link, with filters for segment, owner, and risk.

Publish that renewal-risk table as an artifact for sales leadership, filterable by segment and owner.

Renewals / FY26-Q3

Run it on a schedule

Risk moves week to week. Type /schedule in the prompt, or open Scheduled in the Cowork sidebar, and the customized skill rescores the book and refreshes the artifact before your Monday forecast call.

/schedule Every Monday at 7am, rerun the renewal risk audit on the current 90-day book, refresh the artifact, and DM me any account that moved to red since last week.

Renewals
Scheduled taskActive
Weekly renewal risk audit

Rescores the 90-day renewal book on usage, sentiment, and open commitments, refreshes the artifact, and DMs new reds.

Every Mondays at 7:00amOpen in Cowork

5. Share with your teammates

Your customized skill now carries your scoring rubric, your usage thresholds, and your save-play library. Share it so every CSM and AE in the segment runs the same audit and the forecast call argues about action, not definitions.

What changes for the renewal motion