Loading

Repurpose content across channels

A blog post, a LinkedIn thread, and short social posts from one webinar, each in your voice.

10 minMarketingClaude Cowork
Loading

Set up

Try a plugin

The Marketing plugin holds skills for content and campaign work. Describe the task and the relevant one runs. If your admin manages plugins and it's not available yet, skip this step. The prompt below works without it.

MarketingCreate content, plan campaigns, and analyze performance across marketing channels. Maintain brand voice consistency, track competitors, and report on what’s working.
Add
/draft-contentDraft blog posts, social media, email newsletters, landing pages, press releases, and case studies with channel-specific formatting and SEO recommendations.
Open in Claude
/brand-reviewReview content against your brand voice, style guide, and messaging pillars.
Open in Claude
/campaign-planGenerate a full campaign brief with objectives, audience, messaging, channel strategy, content calendar, and success metrics.
Open in Claude

Connect your tools

Claude is more powerful when it works directly with your systems. You control permissions and access. Learn about tool access.

Add a connector for each tool you want Claude to use.

HubSpot
Read your published blog posts so the new draft matches your live voice and structure.
Connect
Google DriveOptional
Write the long-form drafts to Docs for review and pull brand assets from Drive.
Connect
NotionOptional
Read the content calendar so the angles don't duplicate what's already scheduled.
Connect

Set your working folder

Drag the files you'll use (transcript, slides, attendee questions, your brand-voice guide) into one folder on your machine, then give Claude access to it in the Claude desktop app. Claude reads from it and writes the drafts back to it. If you'll do this after every webinar, create a project from the parent Webinars folder so instructions, memory, and scheduled runs stay attached.

Webinars / apr-platform-overview
platform-overview-transcript.txtApr 10, 202662 KB
platform-overview-slides.pdfApr 9, 20263.1 MB
attendee-questions.txtOptionalApr 10, 20268 KB
brand-voice-guide.pdfOptionalJan 14, 2026412 KB
In Cowork’s chat bar:Webinars / apr-platform-overview

The prompt

Copy this into Claude

Draft a blog post, a LinkedIn thread, and three short social posts from this webinar. Match the voice of our recent HubSpot posts, and lead each piece with the strongest point from the talk rather than a recap of the agenda.

Webinars / apr-platform-overview

Why this works

Prompt

Name each output format. "Blog post, LinkedIn thread, three social posts" tells the skill which channels to write for, the same insight becomes a 1,000-word article with H2s for the blog and a seven-part hook-first sequence for the thread.

Source

Point to real examples for voice. The skill already knows generic marketing register; naming where your published posts live sends Claude to read them through the connector and mirror their sentence length and structure.

Cowork

Drafts save back to the same folder. Claude reads the transcript and slides where they sit and writes each draft back as its own file alongside them, review locally, then publish from wherever you normally do.

Get a better draft

Practice

Add an example to match. Drop an example you like into the folder and Claude matches your structure and voice.

Practice

Ask for options. Add "draft three versions with different angles" and pick the one that works best, or mix the best lines.

Make Claude work for you

Tell Claude your own rules for this task, such as your brand's word counts and voice references, then save what you've done as a skill of your own. A few minutes of conversation and it runs with your standards from then on.

Make what we've done in this task so far into a skill called /repurpose-webinar.

Webinars

Review the skill, and save it if Claude hasn't already.

Make it repeatable

Run it on a schedule

Webinars run on a calendar, so schedule the repurposed drafts for the morning after your webinar. Ask Claude to set up a scheduled task, or open Scheduled in the sidebar, and /repurpose-webinar runs against the newest transcript automatically.

Set up a scheduled task: run /repurpose-webinar every Friday at 9am against the newest transcript in the Webinars folder, and write the blog, thread, and social drafts to that webinar's folder.

Webinars
Scheduled taskActive
Webinar repurpose drafts

Runs /repurpose-webinar against the newest transcript in Webinars and writes the blog, thread, and social drafts to that webinar's folder.

Every Friday at 9:00amOpen in Claude

To use a folder on your computer during a scheduled task, keep your computer on and awake with the Claude desktop app open so Claude can access it.

Share with your teammates

Your /repurpose-webinar skill now carries your brand's word counts, structure, and voice references. Share it so every content writer starts from the same baseline and no one re-derives the house style.

Going forward