Loading

See budget futures side by side, in chat with Claude

Type your budget split and the thing that might change, and Claude draws three scenarios next to each other with a toggle between dollars and percentages. Click any scenario for a one-line read on where the real pressure lands.

15 minFinanceClaude
Loading

1. Describe the task

Scenario planning is more tedious than hard, since it mostly comes down to opening the spreadsheet, cloning the tab, adjusting the numbers, and comparing. When the board call is in an hour, what you actually want is to look at multiple futures side by side and see at a glance which one hurts most. Tell Claude your budget in a sentence along with the thing that might change, and stacked bars stream in next to each other with a toggle between dollars and percentages. Clicking any scenario gets you a one-line read on what it actually means for the organization, which is usually the sentence you need for the board.

Here an ED might lose a major grant and needs to walk into a board call with a clear picture of what that looks like against flat and slight growth. Claude draws side by side, and the proportional cut to programs shows up as a flag before the ED has even clicked in.

We might lose our $400K federal grant next year. Current budget is about $2.1M: Roughly 60% programs, 25% ops, 15% fundraising. Show me three scenarios side by side: We lose the grant, we stay flat, it grows a bit. I want to flip between dollars and percentages, and if I click a scenario give me the one-line version of what it actually means.

2. Give Claude context

The numbers you type in the prompt are the context, and rough is fine since this is a shape comparison rather than a budget. A total figure with a percentage split across your main categories is enough, and if you know which categories are fixed (for example, "ops is mostly rent"), mention it so Claude holds that line steady across scenarios.

Required context

Nothing to upload. Type the numbers directly in your prompt.

3. What Claude creates

Claude draws three stacked bar charts side by side with a toggle at the top that switches between dollar amounts and percentage splits. The dollar view shows you what gets smaller, while the percentage view shows whether the balance of the organization shifts or just shrinks proportionally. Categories that drop get flagged, and clicking any scenario opens a one-sentence note below that translates the numbers into what it would actually mean for operations.

Claude's response with three budget scenario cards side by side — Grant Lost at $1.70M, Stays Flat at $2.10M ringed as the base case, and Modest Growth at $2.35M — each split into programs, operations, and fundraising with a dollar/percentage toggle at top right, a one-line read for each scenario below the chart, and follow-up buttons to hold fundraising flat or show a two-year taper

4. Follow up prompts

Continue the conversation with Claude to refine, expand, or explore further.

Click a button to redraw with a constraint

A proportional cut is rarely what you'd actually do, so the button holds one category fixed and redistributes the gap, showing you where the pressure really lands.

Rerun Scenario A but hold fundraising at the current dollar amount. Show me where the extra cut goes and rewrite the one-liner.

Ask Claude to stretch one scenario across time

A one-time cut looks different from a taper, so asking Claude to redraw with a second year can change the read on what's survivable.

What if the grant doesn't drop all at once? Say we lose half in year one and the rest in year two. Redraw Scenario A across two years and tell me if that changes the read.

Ask Claude to write the board-ready version

The bars show you the shape, but what the board needs is a sentence, and Claude can translate each scenario into what you'd actually say.

For each of the three scenarios, write me the one sentence I'd say to the board. The real tradeoff, not the numbers.

5. Tricks, tips, and troubleshooting

How you word your prompt shapes what you get

Asking for scenarios "side by side" with a toggle "between dollars and percentages" is what gets a comparison view rather than three separate charts. Adding the decision context (for example, "board call in an hour") tells Claude this is about seeing the shape fast, not building a model you'd hand to finance. The same approach works on any multi-scenario question, whether that's staffing plans, program expansion, or anything else where you're weighing three futures and need to see which one hurts.

Check the visual against your own understanding

The proportional cut Claude draws first is a starting point rather than a recommendation, since you know which categories have slack and which are mostly fixed costs. If Scenario A's one-liner doesn't match your sense of where the pain would actually land, tell Claude what you're seeing and the next version gets closer to what you'd actually present.

What to do with the visual next

Hover for options to copy the three-bar comparison as an image for a board deck, or ask Claude to turn it into an artifact if you want to pull it up live in the meeting and click through scenarios with the board watching. You can also ask Claude to write the talking-points version as one sentence per scenario so you walk in ready.

6. Ready to try for yourself?

Try it on the budget question you've been re-cutting in a spreadsheet. Type your rough split and the thing that might change, and let Claude show you the scenarios side by side. Hover over the chart for options to copy an image for the deck.