Loading

See what your campaign goal actually requires

Type a campaign goal and Claude draws the gift pyramid inline, tiered from the lead gift down, with each tier showing how many gifts you need and how many qualified prospects that realistically takes. Drag the goal and the whole shape rebuilds. For when you're wondering whether a campaign is feasible before you say yes to it.

15 minClaude
Loading

1. Describe the task

Every development director has built a gift pyramid at some point, usually in a spreadsheet the week before a feasibility study. The tiers themselves are simple enough to fill in, but what the spreadsheet tends to hide is the prospect math sitting behind each tier. Closing three gifts at the $100K level means having nine to twelve qualified prospects at that level, and most mid-size organizations have four or five. That gap is the actual feasibility question, and it's the number that doesn't show up until someone forces it to.

Here a development director is weighing a $2M capital campaign and wants to see the shape of what that requires before committing to a feasibility study. Claude draws the pyramid inline with the prospect math visible at every tier, and clicking any tier names the gap between what the campaign needs and what a typical organization that size actually has.

We're thinking about a $2M capital campaign. Show me what the gift pyramid needs to look like, meaning how many donors at each tier and how many qualified prospects I'd realistically need behind each one. Let me drag the goal and watch the shape change, and flag the tiers where I'm probably thin.

2. Give Claude context

A goal number is enough to get the shape. Claude uses standard campaign math (roughly a third of the goal from the top one or two gifts, tapering down through five or six tiers, with a 3-to-1 or 4-to-1 prospect-to-gift ratio at each level) to fill in the rest. Asking Claude to "flag where I'm probably thin" is what gets you the prospect gap called out rather than just the gift counts.

Required context

Nothing to upload. Type the numbers directly in your prompt.

3. What Claude creates

Claude draws a tiered pyramid with each tier showing three numbers: the gift range, the number of gifts the campaign needs at that level, and the number of qualified prospects that realistically takes. A slider above lets you drag the goal and watch every tier rebuild. Click any tier and a short note compares the prospect requirement against a typical pipeline, which is where the feasibility question actually lives.

Claude's response with an interactive gift pyramid for a $2M campaign: a draggable campaign-goal slider, summary cards for total gifts needed (94), qualified prospects (288), and thin tiers (2), then a seven-tier table starting at a $200K lead gift, showing gifts, prospects, ratio, and a Thin or Watch status on the top four tiers, with notes explaining why the $200K and $140K tiers are flagged Thin

4. Follow up prompts

Continue the conversation with Claude to refine, expand, or explore further.

Click a tier to see the gap

Click any tier and Claude compares the prospect requirement against a typical pipeline for an organization your size, naming the gap and the two or three ways campaigns usually close it.

Focus on the $100K to $250K tier. How many qualified prospects do I realistically need, how many does a typical org my size have at that level, and what do campaigns usually do when the gap is that big?

Ask Claude to redraw with a constraint

The top of the pyramid carries most of the weight, so telling Claude your lead gift is capped changes everything below it.

Redraw this assuming our lead gift tops out at $250K. What does that do to the rest of the pyramid, and where does the pressure move?

Ask Claude to turn the pyramid into a cultivation timeline

A gift pyramid is a snapshot, but the feasibility question is really about time. Claude can stretch each tier across the months it typically takes to cultivate and close.

For each tier, give me a rough cultivation timeline, meaning how long from first real conversation to close, and lay it out so I can see whether an 18-month campaign is realistic given where our pipeline actually is today.

5. Tricks, tips, and troubleshooting

How you word your prompt shapes what you get

Asking for "qualified prospects I'd realistically need" is what surfaces the 3-to-1 math rather than just the gift counts. A plainer "show me a gift pyramid" tends to produce the tiers without the pipeline reality check, which is the spreadsheet you already know how to build. "Flag where I'm thin" tells Claude to do the comparison for you rather than just stating the requirements.

Check the visual against your own understanding

The prospect ratios Claude uses are sector rules of thumb, and your actual close rate might be better or worse. If you've run a campaign before and know your top-tier conversion is closer to 2-to-1, tell Claude and the prospect counts will tighten accordingly. The pyramid is a stress test, not a verdict on whether to launch.

What to do with the visual next

Hover over the pyramid for options to copy it as an image for a board or campaign committee deck. Ask Claude to turn it into an artifact if you want to bring it into a feasibility conversation live and drag the goal while stakeholders watch the prospect requirements move. You can also ask Claude to write the feasibility memo version, turning each tier's gap into a paragraph you'd hand to a consultant or board chair.

6. Ready to try for yourself?

Try it on the campaign number someone floated in a board meeting. Type the goal and let Claude show you what it actually requires at every tier, then click into the ones where you suspect you're thin.