Loading

See your theory of change in chat with Claude

Describe your program and Claude draws the causal chain inline, inputs through impact, with every arrow clickable to show the assumption behind it. For when you know what you do but have never drawn why it works.

15 minClaude
Loading

1. Describe the task

Most nonprofits have a theory of change somewhere, either implicit in how the team talks about the work or drawn up once for a funder and rarely revisited. The boxes in a logic model are usually easy to fill in. What's harder, and where programs tend to fall apart, are the arrows between those boxes, because each arrow rests on assumptions that rarely get written down. Claude can draw the whole chain inline as you describe your program, making every arrow clickable so you see what each link is actually assuming, and the act of clicking through them is often the first time those assumptions get stated plainly.

Here a program officer runs a youth mentoring program and wants to see where the logic might be thin before the next evaluation conversation. Claude draws the chain from inputs to graduation rates, and clicking any arrow surfaces what has to be true for that step to hold.

I run a youth mentoring program. We pair high schoolers with adult mentors for weekly meetings over a year, and the goal is higher graduation rates. Show me our theory of change, and I want to be able to click the arrows between boxes to see what assumption each one is riding on. Where are the weak links?

2. Give Claude context

No files are needed for this. A sentence or two about who you serve, what you do, and what outcome you're aiming for is enough for Claude to fill in the causal logic between, and asking "where are the weak links" in the prompt tells Claude to focus on the arrows rather than just drawing boxes.

Required context

Nothing to upload.

Optional context

If you have a formal logic model or a paragraph from a grant narrative handy, paste it so the chain gets built from your framing rather than a generic one. That said, starting vague often surfaces assumptions you didn't realize you were making.

3. What Claude creates

Claude draws your program's causal chain as connected boxes running from inputs through outcomes to impact, with every arrow between them clickable. The boxes will look familiar since they're the standard logic model categories, but the arrows are where the real work happens. Click one and a short note surfaces naming the assumption that link depends on, which is often the first time you've seen it written down.

Claude's interactive theory-of-change diagram: connected boxes from inputs through outcomes to impact — program inputs, consistent meetings, trusting relationship, engagement and belief, navigating obstacles, future orientation, on-track behavior, and graduation — joined by color-coded arrows where amber marks links resting on assumption more than data, with a legend for weak assumption versus stronger evidence, a note to click any arrow to see its underlying assumption, and follow-up buttons asking what would break a link and what should be measured

4. Follow up prompts

Continue the conversation with Claude to refine, expand, or explore further.

Click any arrow and Claude expands on what's underneath it, naming the assumption, the things that typically break it, and what early signal would tell you whether it's holding.

Focus on the link between contact hours and stronger school connection. What would have to be true for that to hold, and what would the early warning signs be if it isn't?

Ask Claude to redraw with one thing added

Describe a change to the program and Claude redraws the chain with the new component slotted in, surfacing the assumptions you've just introduced alongside the ones you already had.

Redraw this with a family engagement component added alongside the mentoring. What new assumptions does that introduce, and does it change any of the existing arrows?

Claude takes the assumptions it flagged as shakiest and proposes one concrete thing to track for each, turning the theory of change into a data plan you can bring to an evaluation conversation.

For each of the arrows you flagged as weak, give me one thing I could measure this year to know whether the assumption is holding.

5. Tricks, tips, and troubleshooting

How you word your prompt shapes what you get

Asking "where are the weak links" is what gets you clickable arrows with assumptions under them rather than just a static diagram. A plain "draw my theory of change" tends to produce the boxes without the stress-test. The same phrasing works on any chain of cause and effect, whether that's a policy argument, a product strategy, or anything where the steps sound right but haven't been pushed on.

Check the visual against your own understanding

The assumptions Claude surfaces are a reading of your program, not a verdict. If Claude marks an arrow weak that you've got solid data on, that's useful confirmation. If Claude marks strong an arrow you've been privately worried about, it's worth telling Claude what you've seen so the note under that arrow can be rewritten around your evidence.

What to do with the visual next

Hover over the chain for options to copy it as an image for a slide, or ask Claude to turn it into an artifact if you'd reopen it later to click through again. You can also ask Claude to write the narrative version, which turns the boxes and arrows into paragraphs and gives you a starting draft for the logic model section of your next proposal.

6. Ready to try for yourself?

Try it on the program you run but have never drawn. Describe it in a sentence or two and let Claude show you which arrows are carrying the most weight. Hover over the chain for options to copy an image, or ask Claude to turn it into an artifact.