Loading

Size a market using your research

With Cowork, ask Claude a market question and get back an analysis with professional deliverables. Claude researches, calculates, and outputs a PowerPoint presentation, Excel workbook with detailed methodology, and Markdown source document with citations.

15 minClaude Cowork
Size a market using your research result

1. Describe the task

In Cowork, Claude runs market sizing end-to-end: research, analysis, and formatted deliverables. Feed it existing research or company data as a starting point, or let it work from scratch.

Describe the market you're sizing and specify your outputs: a presentation, an Excel workbook, a source document with citations. Claude handles the methodology and saves finished files to your computer.

I need a market sizing analysis for the enterprise project management software space in North America.

Include TAM/SAM/SOM calculations with your methodology, key market drivers and growth projections, competitive landscape overview, and investment implications.

Output as:

  • Executive PowerPoint (10-12 slides)
  • Excel workbook with detailed calculations
  • Markdown source document with all citations

Source all claims.

2. Give Claude context

Cowork is a workspace in Claude, available in the Claude Desktop app and — with remote sessions (check availability for your plan) — on web and mobile. When you start a task from the Claude Desktop app, Claude reaches your local files through the app while it's open, and the files it uses are processed on Anthropic's servers. Claude saves deliverables to your computer the same way. The more context you provide, the more targeted the analysis.

What to expect: After your initial prompt in Cowork, Claude may ask you questions, like market focus, geographic scope, time horizon, and existing assumptions. It then builds a plan you can review in the sidebar. This helps it produce more targeted, finished analysis with less back-and-forth.

Required context

To get started:

  • Download Claude Desktop and start a Cowork session
  • Select Work in a folder in the chat bar to give Cowork access to your existing research, company data, or templates
  • You can also use the + button to add individual files

3. What Claude creates

Claude researches the market, applies the TAM/SAM/SOM framework, and generates three coordinated deliverables.

I'll research the North American enterprise project management software market.

Done. I've created three files:

1. Enterprise_PM_Market_Sizing.pptx

  • TAM: $12.4B (2024), growing 11.2% annually
  • SAM: $4.8B (enterprise segment)
  • SOM: $720M

2. PM_Market_Calculations.xlsx

  • All calculations with methodology

3. Market_Sizing_Sources.md

  • All data points cited

4. Follow up prompts

Continue the conversation with Claude to refine, expand, or explore further.

Drill into a specific segment

Go deeper on the most attractive market. Focus research on a particular vertical, company size, or geographic sub-market.

"Drill into the mid-market segment (100-500 employees). What's the specific opportunity there and who's winning that space?"

Build a sensitivity model

Make the calculations interactive. Create an Excel model where you can adjust key assumptions and see how the market size changes.

"Turn the Excel into a sensitivity model. Let me adjust the growth rate, market penetration, and competitive capture assumptions to see different scenarios."

Generate competitor profiles

Research the competitive landscape in detail. Pull together profiles on the key players with recent moves, positioning, and market share estimates.

"Create detailed competitor profiles for the top 5 players. Include recent product launches, funding, reported revenue if available, and positioning."

5. Tricks, tips, and troubleshooting

Start another task while this one runs

Cowork handles the full research and formatting loop. Open a new session from the sidebar for other work. You'll see a grey dot in the sidebar when it needs attention.

Review the plan before it runs

Cowork builds a research plan visible in the sidebar. Check that it's covering the right segments, geographies, and frameworks before it starts pulling data.

Triangulate estimates

Cross-check bottom-up calculations against analyst reports. Claude surfaces data; you decide what it means.

6. Ready to try for yourself?

Give Cowork a market sizing question. Come back to a deck, a model, and sourced documentation ready to present.