Loading

Source insights from your tools to build a deck

Claude chases leads across scattered sources, surfaces what no single source shows on its own, and builds a presentation around the through-line.

15 minClaude Cowork
Source insights from your tools to build a deck result

1. Describe the task

Claude follows leads across your connected tools without needing direction at each step. Give it a starting point and it pulls search terms from what it finds, follows people to their updates, follows updates to the data they reference, and reconciles sources that disagree. By the time it builds the deck, it's working from evidence it gathered and cross-referenced itself.

State the decision the deck has to support, lay out the path Claude should follow through your tools, and spell out the deliverables you expect back. The prompt below does all three: it anchors on the consolidation question, names the tracker to start from and the trail to follow outward, and asks for the deck, the appendix, and the brief by name.

I’m prepping for board meeting Friday. Q3 was the quarter where everything happened at once: we shipped the platform consolidation, closed the Apex partnership, and lost two enterprise accounts.

Start with the Q3 project tracker in my local files; it has the key people, channels, and documents. Follow each person across their channels, emails, and the documents they reference. Check the numbers you find against the live sources: the finance report on Drive and the Looker dashboard probably won’t agree on revenue. Figure out which is current, and grab the latest NPS from Delighted while you’re at it.

The board needs to understand whether the consolidation bet is paying off despite the churn. Create a PowerPoint deck (12–15 slides) with speaker notes, an Excel data appendix, and a two-page Word brief. Make an argument, not a summary.

2. Give Claude context

In Claude Desktop, give Claude access to your local files. Point Claude at a Slack channel, a Drive folder, or an email thread to give it a starting point.

Connect Slack and Google Drive through connectors. Claude in Chrome reads current numbers from live dashboards like Looker and Delighted.

What Claude gives you back is mostly determined by what you let it read. One more connected source usually improves the deck more than another rewrite of the prompt, so spend your setup time on access to the channels where the quarter was discussed, the folder with the finance report, and the dashboards you want checked.

Required context

  • Claude Desktop with access to local files
  • At least one connected source: Slack, Google Drive, or email
  • Claude in Chrome for the dashboard checks the example prompt asks for

Optional context

  • Previous quarter’s board deck (for continuity and comparison)

3. What Claude creates

Claude works outward from the starting point you give it, pulls context from each source it finds, and saves three files locally: a presentation with narrative structure, a supporting data appendix, and an executive pre-read. Through Claude in Chrome, it opens the dashboards you named in new browser tabs and pulls the live numbers directly.

Here’s what I found and how I pieced it together:

I started with the Q3 project tracker, which pointed me to #platform-consolidation on Slack. The kickoff thread from July identified the core team: @maria (engineering), @james (partnerships), and @priya (customer success). From there:

  • @maria’s weekly updates in #engineering-updates gave me the velocity metrics and the 22% cost reduction from consolidation.
  • @james’s messages in #partnerships led me to the Apex term sheet in your local files and the close date (September 28).
  • @priya flagged the two enterprise losses in #customer-success. I found the full churn details in a CSV on your desktop and the related email thread where both customers cited migration friction.
  • The finance team’s Q3 report on Drive shows $4.2M revenue, but I pulled the Looker dashboard via Chrome and it shows $4.6M — the difference is the Apex revenue that closed after the report was finalized. I used $4.6M and noted the discrepancy in the appendix.
  • Current NPS from Delighted (via Chrome): 47, down from 52 last quarter. The drop tracks with the two enterprise losses.

The quarter’s argument in one sentence: The platform consolidation cut engineering costs 22% and landed the Apex partnership, but migration friction cost you two enterprise accounts — and the retention data shows that’s a fixable execution problem, not a product problem.

I’ve saved three files:

  1. Q3 Board Presentation (q3-board-deck.pptx): 14 slides with speaker notes and anticipated board questions.
  2. Data Appendix (q3-data-appendix.xlsx): Six tabs covering revenue reconciliation, customer retention, NPS trends, engineering velocity, pipeline, and Apex partnership economics.
  3. Executive Brief (q3-executive-brief.docx): Two-page pre-read framing the consolidation bet and what the churn data actually shows.

4. Follow up prompts

The first deck is a draft to direct. Each follow-up below pushes on something the first pass produced: the slide count, the framing each board member needs, and the weak points in the argument.

Tighten the deck before you rehearse

Fourteen slides is more deck than most board slots hold. Cutting is easier when the appendix can absorb the detail.

Cut the deck to ten slides without losing the argument. Fold the engineering velocity detail into the appendix, merge the churn slides, and keep the revenue reconciliation slide intact. Update the speaker notes to match.

Pre-brief each board member on what matters to them

Claude already knows the quarter’s full context. Use that to draft targeted pre-reads before the meeting.

Draft a Slack message for each board member based on what they’ll care about most. The CFO gets the revenue reconciliation and Apex economics. The product lead gets the consolidation impact and engineering velocity. The customer advocate gets the churn story and the NPS data. Personalize each one — don’t just cut the same deck three ways.

Stress-test the narrative before you present it

The hardest board questions come from the data you glossed over. Claude has read every source and knows where the weak points are.

You’ve seen all the raw data. Play devil’s advocate — what are the three toughest questions the board could ask about this quarter, and where is our narrative weakest? Then update the speaker notes with how to handle each one, citing specific data points from the appendix.

5. Tricks, tips, and troubleshooting

Point Claude at a starting resource and tell it to follow what it finds

Claude can pull search terms from what it reads, so a document that names people, channels, and files gives it more threads to follow across your tools. A project tracker or kickoff doc works well. Once you have the tools you'd like Claude to access, tell it to work outward: "Follow each person across their channels, emails, and documents they reference. Check data against other sources." It can sustain that work across as many steps as the task requires.

Check the reconciled numbers before the board does

When sources disagreed, Claude chose a figure and noted the discrepancy in the appendix. Before the deck leaves your desk, open the revenue reconciliation tab, confirm the figure it chose matches the system you treat as the source of truth, and spot-check the slide that cites it.

Give it last quarter’s deck

Drop the previous board deck in with your local files. Claude picks up the structure the board has already seen and keeps the metrics comparable quarter over quarter.

6. Ready to try for yourself?

Point Claude at your quarter.