Loading

SOX & controls documentation

Process narrative, RCM, and flowchart, drafted from your walkthrough notes.

10 minFinanceClaude Cowork
Loading

Set up

Try a plugin

The Finance plugin ships with /sox-testing and other close and compliance skills as a starting point, already structured to list the controls to test and build testing workpapers. If your admin manages plugins and it's not available yet, skip this step. The prompt below works without it.

FinanceStreamline finance and accounting workflows, from journal entries and reconciliation to financial statements and variance analysis. Speed up audit prep, month-end close, and keeping your books clean.
Add
/sox-testingGenerate SOX sample selections, testing workpapers, and control assessments.
Open in Claude

Connect your tools

Claude is more powerful when it works directly with your systems. You control permissions and access. Learn about tool access.

Add a connector for each tool you want Claude to use.

Set your working folder

Drag the files you'll use (your walkthrough notes, prior-year narrative, the RCM template, system screenshots) into one folder on your machine, then give Claude access to it in the Claude desktop app. Claude reads from it and writes the narrative, matrix, and flowchart back to it. If you'll document several processes this cycle, create a project from the parent Controls folder so the template and house style stay attached.

Controls / Order-to-Cash
walkthrough-notes-OTC.docxAug 21, 202638 KB
RCM-template.xlsxJan 12, 202624 KB
prior-year-narrative-OTC.pdfMar 9, 2025312 KB
system-screenshots/Aug 21, 20266 items
In Cowork’s chat bar:Controls / Order-to-Cash

The prompt

Copy this into Claude

Here's how this process runs. Write the process narrative in our standard format, build the risk and control matrix mapping each risk to its control, owner, and frequency, and draw the flowchart. Flag any step where a control looks missing or a segregation of duties issue shows up.

Controls / Order-to-Cash

Why this works

Prompt

Start from the current state. "Here's how this process actually runs" anchors the documentation in operational reality, not last year's narrative, so the matrix matches what auditors will walk.

Prompt

Ask for related outputs in one prompt. Naming the narrative, the matrix, and the flowchart in one prompt keeps them consistent with each other; the same step number means the same thing in every file.

Prompt

Ask it to flag what's missing. Asking to "flag any step where a control looks missing" so you can find the gaps while documenting, when they're still easy to fix.

Source

Let the working folder supply the format. Your RCM template and prior-year narrative sit in the working folder, so "our standard format" resolves to your actual columns and headings without you pasting them in.

Get a better draft

Practice

Add an example to match. Drop an example you like into the folder and Claude matches your structure and voice.

Practice

Ask it to flag uncertainty. Add "flag anything you're not confident about" so you know where to look first when you review the draft.

Make Claude work for you

Tell Claude your own rules for this task, such as your RCM columns and your control-ID scheme, then save what you've done as a skill of your own. A few minutes of conversation and it runs with your standards from then on.

Make what we've done in this task so far into a skill called /controls-package.

Controls / Order-to-Cash

Review the skill, and save it if Claude hasn't already.

Make it repeatable

Run it on every walkthrough

Give Claude access to the parent Controls folder, where process owners drop their walkthrough notes. Ask Claude to set up a scheduled task, or open Scheduled in the sidebar, and /controls-package runs on each new walkthrough added to the Controls folder.

Set up a scheduled task for weekdays at 9am: check Controls for any new walkthrough file, run /controls-package against it, and write the narrative, RCM, and flowchart to a subfolder named for the process. Skip any walkthrough older than its package, and never overwrite an existing file.

Controls
Scheduled taskActive
Controls documentation package

Runs /controls-package on every new walkthrough in Controls and writes the narrative, matrix, and flowchart to a process subfolder.

Every weekday at 9amOpen in Claude

To use a folder on your computer during a scheduled task, keep your computer on and awake with the Claude desktop app open so Claude can access it.

Share with your teammates

Your /controls-package skill now carries your RCM columns, your control-ID scheme, and your narrative voice. Share it so every process owner produces the same package, and internal audit sees one consistent format across the cycle.

Going forward