Loading

Stress-test your financial plan across scenarios

Claude Opus 5.5 tests a financial plan against a full range of possible outcomes, traces how each risk cascades through the rest, and builds a working model you can adjust yourself.

15 minPersonalClaude

1. Describe the task

Claude Opus 5.5 synthesizes across your full set of financial documents before building anything. It connects variables that most calculators treat independently — tax brackets, withdrawal sequences, Social Security timing — and reasons through how they cascade over decades.

Describe your situation and what you want to understand. Your financial documents, covered in the next section, provide the detail. Opus 5.5 determines the approach, runs the analysis, and produces working spreadsheets and scenario explorers. From there, you can keep working in Claude for Excel.

I’m 52, hoping to retire at 62. My partner and I have about $1.2M across a 401(k), Roth IRA, and taxable brokerage. I make $185K, he makes $95K, we spend about $8,500/month. Mortgage is paid off in 2031. Not sure if we should be doing Roth conversions now while we’re in a lower bracket.

I’ve uploaded our tax returns, investment statements, Social Security estimates, and budget. Where does this plan break and what are the highest-leverage moves?

2. Give Claude context

The more complete your uploads, the more connections Claude can find across your tax situation, investment accounts, and benefit estimates.

Required context

Upload your financial documents: tax returns, investment account statements, Social Security benefit estimates, and a monthly expense breakdown.

Tax ReturnPDF
Account StatementPDF
Tax ReturnPDF

Optional context

For complex, interdependent variables, raise the effort level in the model menu.

3. What Claude creates

Opus 5.5 produces a working financial model with probability distributions across a range of modeled scenarios, an interactive scenario explorer, and a clear action plan. Keep in mind, Claude produces outputs based on the documents you provide. You should review any strategies with a qualified financial professional before acting on them. Here’s the kind of analysis you’ll get:

I’ve read through all your documents. Before building anything, I want to flag something: your mortgage payoff in 2031, your peak earnings window, and the Roth conversion opportunity all overlap. That’s actually a timing advantage most calculators would miss. Here’s what I found.

Financial snapshot: Combined income, savings by account type, monthly spending, savings rate, and estimated Social Security benefits.

Monte Carlo results: Estimated success rate to age 92 based on historical return distributions, median portfolio at key ages, and the 10th-percentile downside. These results shift meaningfully when you change the underlying assumptions, which the scenario explorer lets you do.

Potential vulnerabilities in the model: Sequence-of-returns risk. A bear market in your first two retirement years drops estimated success rates significantly. The same downturn a decade later barely registers.

Three strategies with the largest impact on estimated success rate: Roth conversion ladder, delaying Social Security to 70, and a two-year cash buffer, each with a modeled impact on the probability distribution.

Interactive scenario explorer: Toggle strategies on and off and watch the probability distribution shift. Adjust returns, inflation, and spending assumptions.

Downloadable spreadsheet: Adjustable inputs, Monte Carlo results, Roth conversion schedule, withdrawal sequence, and year-by-year tax projections.

Important: This analysis models scenarios based on the inputs you provided and general financial principles. It does not account for your full financial picture, tax situation, or personal circumstances the way a licensed advisor would. Review any strategies with a fee-only financial planner or CPA before making changes to your plan.

4. Follow up prompts

Continue the conversation with Claude to refine, expand, or explore further.

Stress-test a life change

Opus 5.5 stays with the full complexity when you throw a wrench in the plan. Describe a scenario and it re-runs the entire analysis, tracing how one variable ripples through income, taxes, withdrawal sequences, and long-term success rate without simplifying away the interactions.

What if I lose my job at 57 and can only find work at $120K? How does that change the Roth conversion window?

Take the model into Excel

Opus 5.5 produces downloadable spreadsheets you can open in Claude for Excel to keep adjusting. Change an assumption, test a new scenario, or extend the projections without rebuilding anything from scratch.

I want to play with the inflation assumptions. What happens to the withdrawal sequence if we get a 5% inflation year in 2029?

Ask what you’re missing

Opus 5.5 reasons across finance and tax at domain-expert level and will surface things you didn’t think to ask about, like a narrow window for conversions created by a tax bracket transition or a withdrawal order that saves you money over decades. Push it further.

What would a financial planner flag about this plan that I haven’t asked about?

5. Tricks, tips, and troubleshooting

Start with your situation

If you aren't sure about the approach you'd like to take, describe your financial situation and what you want to understand. Opus 5.5 identifies an analytical approach from your context on its own.

Upload everything at once

Opus 5.5 synthesizes across your full document set before building anything, finding interactions between your tax returns, investment statements, and Social Security estimates that cascade through each other. The more complete the picture, the stronger the analysis.

Run longer analyses

If your financial documents are already on your computer, Claude Desktop can read them directly from a folder rather than uploading individually. For complex plans with many accounts, tax considerations, and interdependent variables, Claude handles longer-running analysis without hitting context limits, spinning up sub-agents to model different scenarios in parallel before synthesizing the results.

Start another task while this one runs

Financial modeling runs across many variables and scenarios. Start another task from the sidebar for other work. The dot or icon beside this task in the sidebar changes when it needs attention.

6. Ready to try for yourself?

Try Opus 5.5 with your financial plan and see how changing one input ripples through the entire model.