Loading

Turn research into presentations

Learn how to turn research into presentations that stick. Claude helps translate findings into slide outlines and speaker notes that show what's compelling, how to structure the story, and which visuals would help—giving you the framework to build your presentation.

15 minEducationClaude.ai

1. Describe the task

Combine your research expertise with Claude's ability to extract themes and restructure content. Together, you'll learn to identify compelling findings, build narrative arcs, and create clarifying visuals while Claude handles the formatting details.

Tell Claude about your presentation context and then ask to extract key findings and create structured presentation materials from your research paper and any supporting data.

I'm uploading our group paper on sleep quality and academic performance. We have 12 minutes to present to a mixed audience of professors and students, with 4 presenters sharing the time. Analyze this research to:

  • Extract the 3-4 most compelling findings that will resonate with our audience
  • Create a logical narrative flow that builds from problem to insights to implications
  • Design visual slides that simplify complex data without losing accuracy

Then create:

A Canva slide deck outline with clean visuals, data charts, and transitions—we'll open this in Canva to refine and add our own style

Speaker notes document with minimalist design, box structures, muted color palette, and clean sans-serif hierarchy. Add elements like a split workspace/reference column layout and use a functional modernist aesthetic so this document is easy to use while preparing.

2. Give Claude context

Provide your research materials and connect tools so Claude can create visual presentation elements and structured outlines.

Required context

Upload your research paper, any research data files, and your assignment rubric. Click the (+) button in the chat bar to browse through your files, or alternatively, drag and drop files into the chat box area.

Connect the Canva connector so Claude can generate complete slide decks that you can open and edit directly.

Enable the Google Drive integration for Claude to pull relevant files without manual uploads.

Google Drive
Connect
Canva
Connect
Browse all connectorsOpen in Claude
Your completed group paperPDF
Any data files if separate from the paperFILE
Your completed group paperFILE

3. What Claude creates

Claude transforms your research into presentation materials structured for clarity and impact—slides outlined with sections from your research that are ready for editing and speaker notes that distribute content logically across presenters.

After analyzing your research, I've identified several compelling themes and connections:

1. Canva Presentation - Structured around discovered themes (ready for your refinement):

  • Slides organized by the patterns that emerged from your data
  • Visualizations that highlight unexpected correlations (sleep quality's 0.4 GPA impact connects to the 2.5x depression increase)
  • A narrative arc that builds from individual behaviors to systemic implications
  • Open in Canva to adjust design, emphasize key points, and add your own visual style

Choose your preferred design:

Design Option 1 | Design Option 2 | Design Option 3

2. DOCX Speaking Script - Maps how insights build on each other:

  • Each section reveals findings that set up and reinforce the next discovery, creating a cohesive analytical journey
  • Transitions that show how separate data points form a larger pattern when connected
  • Natural progression where each presenter's insights become foundation for the next speaker's revelations
  • Open in Word to personalize language, add your own examples, and practice your delivery style

View your speaker notes

4. Follow up prompts

Continue the conversation with Claude to refine, expand, or explore further.

Test your understanding

Practice articulating your findings out loud to catch unclear explanations before the actual presentation. Use voice mode on your mobile device to transcribe your presentation out loud and receive feedback.

I'm going to present my main findings as I would during the actual presentation. Tell me if my explanation is clear, if I'm missing important nuances, or if I should emphasize different aspects.

Refine specific slides

Iterate on the first output, by requesting alternative approaches for sections that aren't communicating effectively.

Slide 7 feels cluttered and the data visualization isn't clear. Here's what I want to communicate: [your idea]. Can you suggest three different visual approaches? I'll pick the one that fits best.

Prepare for Q&A

To ensure you're well-prepared for your presentation, ask Claude to help you anticipate potential questions so you can develop your thinking and practice responses beforehand.

Based on this presentation, what questions might professors ask? What are potential counter-arguments or opposing viewpoints I should prepare to address? I'll give you my responses and you can help me strengthen my answers.

5. Tricks, tips, and troubleshooting

Start with what you can't explain

When preparing for a presentation, tell Claude which parts of your own research you find hard to explain clearly. Claude can help you articulate complex concepts with clear language and relevant analogies.

Prevent formatting issues

Claude can make formatting errors, so explicitly mention to check for mistakes in your prompt. Ask Claude to verify no text or elements overlap and to use appropriate font sizes to prevent overcrowding on slides.

Use Claude for the heavy lifting

Let Claude quickly outline important sections and save you time that may have been spent copying and pasting content. After the first pass, use Claude to iterate on larger structural changes while tweaking colors and smaller details yourself.

Work iteratively

If the output isn't quite right, be specific in your request to Claude about what to change. Claude can regenerate sections, adjust color schemes, or restructure content based on your feedback.

6. Ready to try for yourself?

Work with Claude to understand how to best structure your research so you can present with genuine understanding and clarity.