Loading

Understand and extend an inherited spreadsheet

Understand existing formulas and structure then add new data while preserving the original logic.

15 minFinanceClaude
Understand and extend an inherited spreadsheet result

1. Describe the task

Inherited spreadsheets carry hidden complexity—formulas referencing other formulas, assumptions buried across tabs, calculations that cascade in undocumented ways. Before extending a model, you need to understand how it works.

Claude reads your spreadsheet's formulas and any existing documentation, then explains what it finds. Claude can annotate the spreadsheet itself, adding cell comments that explain complex formulas, documenting assumptions, and flagging logic that wasn't clear before. You get both an explanation and a marked-up file you can reference later.

Once you understand the structure, Claude extends the model following the original patterns and comments any new formulas it adds.

I inherited this SaaS revenue model when Marcus left. Finance needs Q1-Q3 2026 projections by Thursday. There's a Legend tab with some basics, and a few cell comments on formulas. Can you read through those, then help me understand the rest? Specifically:

  • How the four tabs connect to each other
  • What the seasonality adjustment and CAC Payback formulas are actually doing
  • Anything important that isn't documented

Add some visual elements so I can see the trends at a glance—data bars on the margins, or a column showing growth from baseline. And add comments explaining any complex formulas. Then extend the model through Q3 2026, following Marcus's patterns.

2. Give Claude context

Upload the spreadsheet so Claude can read formulas and trace cell references directly.

Required context

Make sure file creation is enabled in settings so Claude can produce an extended version with working formulas.

Click the (+) button in the chat bar to browse through your files or, alternatively, drag and drop the spreadsheet and any additional data files you want to analyze into the chat box area.

Revenue ModelXLSX

Optional context

Turn on Extended Thinking for Claude to develop sophisticated layouts and logic during multi-step tasks.

3. What Claude creates

Claude explains the tab structure and hidden logic, adds sparklines to surface trends and comments to explain formulas, then extends the model. The new spreadsheet matches the original conventions so the file stays coherent.

I've read Marcus's Legend tab and cell comments. Here's the full picture.

The color coding (from Legend):

  • Blue = hardcoded inputs you can edit
  • Black = formulas calculating within the same sheet
  • Green = formulas pulling from other tabs (change the source, these update)
  • Yellow highlight = key assumptions to review each quarter

What the cell comments explain:

Seasonality adjustment (Customer Metrics F4): Marcus's comment: "The division normalizes out last quarter's seasonality before applying this quarter's." The formula =E4*1.1*B$24/B$27 takes prior quarter × growth × (current season ÷ prior season). This prevents double-counting when moving from Q4's 1.15 factor to Q1's 0.88.

CAC Payback (P&L B26): The comment flags an important caveat: "Uses total S&M, not just direct acquisition costs." If S&M includes brand marketing, this metric looks worse than a pure CAC calculation.

What Marcus didn't document:

  • Average customer revenue: The formula (Beginning + Ending)/2 * ARPU averages customer count because customers acquired mid-quarter generate partial revenue. Not explained anywhere.
  • Headcount lag: Actual headcount in 2025 references the prior quarter's required number, modeling hiring delay. The comment mentions the lag but not why it matters for forecasting.
  • Tax edge case: MAX(Operating Income, 0) prevents negative taxes on losses. Easy to miss.

What I preserved:

  • All 348 original formulas and cross-sheet references
  • Legend tab and existing cell comments
  • Color coding conventions throughout

What I added:

  • Q1 2026 through Q3 2026 in columns J through L across all tabs
  • Sparklines in a "Trend" column showing patterns at a glance: Line sparklines for customer counts—you can see Q4 spikes and Q1 dips clearly; Column sparklines for revenue—the varying bar heights show seasonality; Line sparklines with high/low markers on margins—spots your best and worst quarters
  • "vs Q1'24" column showing growth from baseline (Total customers +100%, revenue +96%)
  • Cell comments explaining undocumented patterns (revenue averaging, Q1 slowdowns, CAC methodology)
  • Comments on complex formulas I extended

The sparklines show seasonality patterns—Q4 spikes, Q1 dips—without you scanning numbers. Hover over cells with red corners to see the comments. Test the model: change Enterprise churn in Assumptions and watch it cascade through all tabs.

4. Follow up prompts

Continue the conversation with Claude to refine, expand, or explore further.

Create a changelog for what you modified

When you extend or modify a model, documenting what changed makes future handoffs cleaner and protects you if questions arise.

Can you create a summary of every change made to this file? List what was added, what formulas were extended, and what assumptions I should call out as new.

Update with actuals and analyze variance

The quarter closed. Now you need to replace projections with actual results and understand where the forecast diverged from reality.

Q4 2025 closed at $8.2M revenue versus the $8.5M forecast. Update the model with actuals and break down the variance—how much came from customer count versus ARPU versus churn? I need to explain the miss to leadership.

5. Tricks, tips, and troubleshooting

Choose Opus for complex financial models

Sonnet handles simple spreadsheets well. But inherited models with cross-sheet dependencies—where changing one assumption cascades through four tabs—benefit from Opus 5.5's deeper reasoning. The extra time per response pays off in fewer formula errors, better pattern recognition, and polished output files with working formulas, formatting, and annotations intact.

Ask Claude to annotate the file

Cell comments travel with the spreadsheet—unlike external docs that get separated and lost. Ask Claude to add comments explaining complex formulas directly in the file, so the explanation lives where you need it.

Add features to visualize patterns

Ask Claude to add sparklines or embed charts next to key metrics to show clear trends. You'll instantly see which quarters spike, where margins dip, how segments compare. When you present the model, stakeholders grasp the story without scanning rows.

6. Ready to try for yourself?

Work from previous financial models with clear understanding and logic. Upload inherited spreadsheets and ask Claude to show you how they work so you can extend with confidence.