Loading

Update your financial model after earnings

Cowork pulls the release and transcript from S&P and checks them against your financial model. You take the flags into Claude for Excel to edit the cells, then open the deck in Claude for PowerPoint to build the page.

15 minFinanceClaude Cowork
Loading

1. Describe the task

The print drops after hours and the stock is moving. You've got the model in a folder somewhere, the release open in one tab, the transcript in another, and a PM meeting in the morning.

In Cowork, Claude pulls the earnings release and call transcript through the S&P Global connector, reads your model from the attached folder, and tells you where your forecast was off — and which assumptions the transcript doesn't back up. You take that brief into Claude for Excel to make the cell changes, then open the deck in Claude for PowerPoint. The Excel-to-PowerPoint handoff carries the conversation, so Claude already knows which cells you changed when you build the page.

Claude handles the data pull and the cross-referencing; you make the call on what moves.

ACME just jumped 8% after hours — what's driving this? I need to update my model and build a page for tomorrow's PM meeting.

Steps:

  • Pull the earnings release and call transcript from S&P
  • Read my model in the folder and flag where my forecast was off
  • Tell me which assumptions the transcript doesn't support
  • Give me a brief I can take into Excel — cell refs, what to change, why

Show me the flags before I touch anything.

2. Give Claude context

Cowork pulls earnings data through the S&P Global connector and reads your model from the attached folder — that's where the cross-referencing happens. Cell edits happen in Claude for Excel with the workbook open, and the conversation carries into Claude for PowerPoint so the deck build picks up where you left off.

Required context

Attach your portfolio folder with the model. Enable the S&P Global connector. Have Claude for Excel and PowerPoint add-in installed — that's where the cell edits and slide builds happen.

Portfolio folder
ACME valuation model
Prior PM deck
ACME valuation model
In Cowork’s chat bar:Portfolio folder

3. What Claude creates

A brief you can act on: what moved the stock, where your forecast was off, and the exact cells to look at when you open the workbook.

What moved the stock — Q4 FY26

  • Revenue: $2.72B — beat $2.58B guide, $130M above your $2.61B forecast
  • Adj. EPS: $2.05 — beat $1.90 Street
  • Gross margin: 45.7% vs. your 42.4% implied — this is the driver

1 assumption to review

Assumptions!C7 — FY28E gross margin at 43.0%

Management didn't guide FY28 on the call. Baird asked about out-year margin durability; CFO said "2026 is an investment year, benefits build into 2027" — nothing past that. Your 60bp expansion in FY28E is your call, not theirs.

In your Excel workbook

With the Claude for Excel add-in installed, paste this into the sidebar with the workbook open:

Q4 print: rev $2.72B (beat), GM 45.7% vs my 42.4%.

Flag on Assumptions!C7 — FY28E GM at 43.0%, mgmt didn't guide past FY27. Walk me through C7, then build best/base/worst scenarios on the margin range.

Once you've signed off on the cells, open the deck in Claude for PowerPoint. The conversation carries from Excel, so the page build already knows what changed.

4. Follow up prompts

Continue the conversation with Claude to refine, expand, or explore further.

Compare to your forecast

In Cowork, ask where the actual landed against what you had.

oh ok how does the actual number compare to what I had in my model?

Check an assumption against the call

See if management said anything that should move a specific cell.

is my FY28 gross margin too aggressive? what did they actually say about out-year margins on the call

Build scenarios in the workbook

In Claude for Excel, once you've signed off on the assumptions.

ok keep the 43% — build me best/base/worst around the margin range in a new Scenarios tab

5. Tricks, tips, and troubleshooting

Ask Cowork for the Excel-ready brief

End your Cowork session by asking for a one-paragraph brief with the cell refs — that's what you paste into the Claude for Excel sidebar. Tighter than scrolling back through the chat.

Click the cell reference

When Claude flags Assumptions!C7 in the Excel sidebar, click it and Excel jumps to that cell. Check the number before you agree to change anything.

Excel to PowerPoint carries the conversation

When you open the deck in Claude for PowerPoint, it already knows what you changed in Excel. You're not re-explaining the print or the thesis — just say "build me the page."

Save it as a skill

Post-earnings is the same loop every quarter. Once the Cowork conversation works, save it as a skill so the next print starts one click in.

6. Ready to try for yourself?

Try it on your next earnings print. Attach your model folder in Cowork, ask what moved the stock, and review the flags before anything changes.