Loading

Variance to exec slides

Three board-ready slides built from the variance workbook.

10 minFinanceClaude Cowork
Loading

Set up

Try a plugin

The Finance plugin ships with /financial-statements and seven other close-week skills as a starting point, it already knows how to read a variance table and frame it for an exec audience. If your admin manages plugins and it's not available yet, skip this step. The prompt below works without it.

FinanceStreamline finance and accounting workflows, from journal entries and reconciliation to financial statements and variance analysis. Speed up audit prep, month-end close, and keeping your books clean.
Add
/financial-statementsGenerate financial statements (income statement, balance sheet, cash flow) with period-over-period comparison and variance analysis.
Open in Cowork
/variance-analysisDecompose financial variances into drivers with narrative explanations and waterfall analysis.
Open in Cowork

Connect your tools

Claude Cowork is more powerful when it works directly with your systems. You control permissions and access. Learn about tool access.

Navigate to Customize → Connectors in Cowork to set up.

Microsoft 365
Read the variance workbook and write a real .pptx with editable charts and your master layout.
Connect
Google Drive
Pull last quarter's deck and the brand template from the shared FP&A folder.
Connect
NetSuiteOptional
Pull the actuals straight from the GL when there's no workbook yet.
Connect

Set your working folder

Drag the files you'll use (the variance workbook, last quarter's deck, the list of known one-timers) into one folder and point Cowork at it. Cowork reads from it and writes the .pptx back to it. Create a Cowork project from your board-prep folder so the materiality threshold, the slide template, and the CFO's preferred phrasing stay attached.

FY26-Close / Board-prep / March
variance-mar-2026.xlsxApr 4, 202696 KB
Q4-board-finance.pptxJan 14, 20262.1 MB
known-one-timers.mdApr 3, 20262 KB
In Cowork’s chat bar:FY26-Close / Board-prep / March

The prompt

Copy this into Claude Cowork

Build the three exec slides from the March variance workbook: a headline page with result vs plan, a drivers page with top movers above our materiality threshold and the known one-timers called out, and an outlook page with what carries into Q2. Match last quarter's deck layout and write the .pptx to the close folder.

FY26-Close / Board-prep / March

Why this works

Prompt

Name each part of the output. Headline / drivers / outlook is the structure the CFO expects; saying it out loud means no fourth slide of filler.

Prompt

Anticipate the audience's first question. Separating non-recurring items on the drivers page is the question leadership always asks first.

Prompt

Point to last quarter's deck as the example. The template is the example, not a description of one.

Source

Store recurring values in project instructions. Materiality lives in the project instructions, so "above our threshold" means your number, every month.

Get a better draft

Practice

Specify the chart type. "Use a waterfall on the drivers page" gets you the chart type that survived last board review.

Practice

Ask for the speaker notes. Add "put the supporting detail in the notes pane, not on the slide" so the page stays clean and the backup is one click away.

Make Cowork work for you

A plugin skill is a starting point. Customize it with your own practices and expertise, or save what you've done as a skill of your own. A few minutes of conversation and it runs with your standards from then on.

Make what we've done in this task so far into a skill, or edit the /financial-statements skill with my feedback.

FY26-Close / Board-prep

Make it repeatable

Run it on a schedule

Board prep is due the same week every quarter. Type /schedule in the prompt, or open Scheduled in the Cowork sidebar, and the customized skill builds the three pages from whatever variance workbook is newest.

/schedule Every Monday at 9am, if a new variance workbook is in FY26-Close/Board-prep, build the three exec slides from it and write the .pptx to that folder.

FY26-Close / Board-prep
Scheduled taskActive
Exec variance slides

Builds the headline / drivers / outlook .pptx from the newest variance workbook and writes it to the board-prep folder.

Every Monday at 9:00amOpen in Cowork

Share with your teammates

Your customized skill now carries your three-slide structure, your materiality line, and your CFO's preferred framing. Share it so every business unit's pages arrive looking like one deck, not five.

What changes for board prep