Loading

Prep the vendor negotiation

Talking points, leverage, and a redline summary from the contract.

10 minOperationsClaude Cowork
Loading

Set up

Try a plugin

The Operations plugin ships with /vendor-review already structured to diff two contract versions into a redline table and turn usage and comparables into leverage. If your admin manages plugins and it's not available yet, skip this step. The prompt below works without it.

OperationsOptimize business operations — vendor management, process documentation, change management, capacity planning, and compliance tracking. Keep your organization running efficiently.
Add
/vendor-reviewEvaluate a vendor — cost analysis, risk assessment, and recommendation.
Open in Cowork
/risk-assessmentIdentify, assess, and mitigate operational risks.
Open in Cowork

Connect your tools

Claude Cowork is more powerful when it works directly with your systems. You control permissions and access. Learn about tool access.

Navigate to Customize → Connectors in Cowork to set up.

Google Drive
Pull the signed agreement, the renewal PDF, and the comparable quotes from the procurement folder.
Connect
Brex
Pull current spend with the vendor so the negotiation opens with the real number, not list price.
Connect
SlackOptional
Pull stakeholder asks and pain points from the vendor channel so the brief covers what the business actually wants.
Connect

Set your working folder

Put the current agreement, the renewal proposal, your usage export, and the comparable quotes in one folder. Cowork diffs the two contracts there and writes the redline table and the brief back next to them. Create a Cowork project from your procurement folder so your fallback positions and standard contract terms stay attached for every renewal.

Procurement / Northwind-renewal-2026
Northwind-MSA-2024-signed.pdfMay 12, 2024412 KB
Northwind-renewal-proposal-2026.pdfApr 18, 2026388 KB
usage-and-comparables.xlsxApr 24, 202638 KB
In Cowork’s chat bar:Procurement / Northwind-renewal-2026

The prompt

Copy this into Claude Cowork

Compare the current agreement to the renewal proposal and summarize every material change as a redline table (clause, current, proposed, our position). Then write the negotiation brief: our leverage, their likely pushback, three asks ranked by value, and the walk-away line. Keep it to one page I can take into the call.

Procurement / Northwind-renewal-2026

Why this works

Prompt

Name the columns you want. Clause, current, proposed, our position: nothing slips through and Legal can scan it in two minutes.

Prompt

Ask for a ranked shortlist. Three, by value. You walk in knowing what to trade and what to hold.

Prompt

Ask for the decision point. The brief isn't done until it says when you'd leave the table.

Source

Ground it in your own spend data. The argument is built from your numbers, not the vendor's slide.

Get a better draft

Practice

Add an example to match. Drop an example you like into the folder and Cowork matches your structure and voice.

Practice

Ask it to flag uncertainty. Add "flag anything you're not confident about" so you know where to look first when you review the draft.

Make Cowork work for you

A plugin skill is a starting point. Customize it with your own practices and expertise, or save what you've done as a skill of your own. A few minutes of conversation and it runs with your standards from then on.

Make what we've done in this task so far into a skill, or edit the /vendor-review skill with my feedback.

Procurement

Make it repeatable

Run it before every renewal

The brief should exist before the vendor's AE books the call. Type /schedule in the prompt, or open Scheduled in the Cowork sidebar, and the customized skill watches the renewal calendar and drops a brief 60 days out.

/schedule Every Monday at 9am, check the contracts spreadsheet for any vendor renewing in the next 60 days, run /vendor-review against that vendor's folder, and write the brief to Procurement/<vendor>-renewal-<year>/.

Procurement
Scheduled taskActive
Renewal negotiation briefs

Weekly, finds vendors renewing in the next 60 days, runs /vendor-review on each, and writes the redline and brief to the vendor folder.

Every Mondays at 9:00amOpen in Cowork

Share with your teammates

Your customized /vendor-review now carries your standard fallback positions, your redline format, and what your Legal team will and won't accept. Share it so every category owner walks into renewals with the same prep.

What changes for the renewal call