Loading

Vendor risk review

Go/no-go on the vendor with required mitigations.

10 minOperationsClaude Cowork
Loading

Set up

Try a plugin

The Operations plugin ships with /risk-assessment and other operations skills as a starting point. /risk-assessment scores each risk by likelihood and impact and lists mitigations with owners. If your admin manages plugins and this plugin isn't available yet, skip this step. The prompt below works without it.

OperationsOptimize business operations — vendor management, process documentation, change management, capacity planning, and compliance tracking. Keep your organization running efficiently.
Add
/risk-assessmentIdentify, assess, and mitigate operational risks.
Open in Claude
/vendor-reviewEvaluate a vendor — cost analysis, risk assessment, and recommendation.
Open in Claude

Connect your tools

Claude is more powerful when it works directly with your systems. You control permissions and access. Learn about tool access.

Add a connector for each tool you want Claude to use.

Google Drive
Connect
Microsoft 365
Connect
IroncladOptional
If your executed contracts live in Ironclad, connect it so Claude can match the vendor's MSA and DPA to the signed record.
Connect

Set your working folder

Drag the files you'll use (the vendor's SOC 2, their questionnaire responses, the DPA and MSA, your risk framework) into one folder on your machine, then give Claude access to it in the Claude desktop app. Claude reads from it and writes the scored memo and mitigation list back to it. If you run vendor reviews regularly, create a project from that folder so your framework, instructions, and memory stay attached.

Vendors / Northwind / risk-review
northwind-soc2-type2.pdfApr 20, 20262.4 MB
security-questionnaire.xlsxApr 18, 202696 KB
northwind-dpa-and-msa.docxApr 18, 2026312 KB
vendor-risk-framework.pdfJan 9, 2026184 KB
In Cowork’s chat bar:Vendors / Northwind / risk-review

The prompt

Copy this into Claude

Score this vendor's SOC 2, security questionnaire, DPA, and MSA against our risk framework. Write the review memo with a clear go or no-go and the required mitigations with owners. Cite the source document and section for every finding.

Vendors / Northwind / risk-review

Why this works

Source

List the sources to read together. "SOC 2, questionnaire, DPA, and MSA" tells Claude to cross-read security evidence and contract terms together, so a control gap and a missing contract clause show up as one finding, not two reviews.

Source

Use your own risk criteria. "Against our risk framework" points the scoring at the document in the folder, so the tier and the go/no-go reflect your thresholds for data sensitivity and access.

Prompt

Ask for a go or no-go recommendation. "Clear go or no-go" plus "required mitigations with owners" makes the memo something procurement can act on, not a list of observations someone still has to interpret.

Prompt

Citations make it auditable. "Cite the source document and section" means every finding traces back to a page in the SOC 2 or a clause in the DPA, so security and legal can verify without re-reading the packet.

Get a better draft

Practice

Add an example to match. Drop an example you like into the folder and Claude matches your structure and voice.

Practice

Ask it to flag uncertainty. Add "flag anything you're not confident about" so you know where to look first when you review the draft.

Make Claude work for you

Tell Claude your own rules for this task, such as your deal-breaker controls and your memo format, then save what you've done as a skill of your own. A few minutes of conversation and it runs with your standards from then on.

Make what we've done in this task so far into a skill called /vendor-risk.

Vendors / Northwind / risk-review

Review the skill, and save it if Claude hasn't already.

Make it repeatable

Run it on every new vendor

Give Claude access to your whole Vendors folder, so it can see each vendor you add. Ask Claude to set up a scheduled task, or open Scheduled in the sidebar, and /vendor-risk runs every weekday morning on any new risk-review folder under Vendors.

Set up a scheduled task for weekdays at 9am: check Vendors for any new risk-review folder, run /vendor-risk against the docs inside, and write the scored memo and mitigation list to that folder.

Vendors
Scheduled taskActive
Vendor risk first pass

Runs /vendor-risk on every new risk-review folder under Vendors and writes the scored memo and mitigation list back to it.

Every weekday at 9amOpen in Claude

To use a folder on your computer during a scheduled task, keep your computer on and awake with the Claude desktop app open so Claude can access it.

Share with your teammates

Your /vendor-risk skill now carries your risk tiers, your deal-breaker controls, and your memo format. Share it so procurement, security, and legal score every vendor the same way and the approval chain reads a consistent memo no matter who ran the review.

Going forward