Loading

Verify statistics from raw data

Learn to evaluate published statistics by checking them against raw data.

15 minResearchClaude.ai

1. Describe the task

Claude's ability to parse manuscripts while simultaneously running statistical analyses on raw data helps you develop a deeper understanding of how to assess research methods and build critical reading skills you'll use throughout your career.

Ask Claude to examine a paper by extracting every statistical claim and rerunning each analysis on the provided data files. This hands-on verification teaches you what to watch for and helps you understand whether the study's conclusions are supported by its data.

I'm reading this paper that's central to my literature review, and I want to understand it more deeply before citing it extensively. I've got the published manuscript and their supplementary data files.

Can you help me verify their statistical claims? Go through the paper systematically and pull out every p-value, mean, standard error, sample size, and test result they report. Then run each analysis yourself using their actual data.

For each statistical claim, show me three things: what the paper states, what you calculated from their data, and whether these match. Flag any problems you notice - things like using wrong tests for the data type, sample sizes that don't add up, or p-values that seem mathematically questionable.

Then build me a detailed Excel workbook where I can see your complete verification. Create separate sheets for each analysis showing your calculations step by step, plus a summary sheet highlighting any issues I should understand before relying on this work.

Make the spreadsheet well-designed and easy to navigate - professional formatting, frozen headers, filtered columns, and clear notes explaining what you found.

2. Give Claude context

Provide the published manuscript and its underlying raw data so Claude can verify every statistical claim and help you understand how thoroughly the analysis supports the conclusions.

Required context

Click the (+) button in the chat bar to browse through your files or, alternatively, drag and drop the manuscript and any additional data files you want to analyze into the chat box area.

ManuscriptPDF
Data filesXLSX

3. What Claude creates

Claude creates a comprehensive audit workbook documenting every statistical check, showing you exactly what to watch for and building your ability to critically evaluate research methods.

Statistical Reproducibility Check Complete

I've verified the statistical claims in "Effects of Chronic Sleep Deprivation on Spatial Memory and Anxiety-like Behavior in C57BL/6 Mice" against the experimental data. Here's what I found:

Verification Summary:

  • 31 statistical claims checked
  • ✓ 22 verified correctly
  • ⚠ 3 minor discrepancies
  • ✗ 6 require attention

Critical Issues to Understand:

1. Sample Size Discrepancy (throughout manuscript)

  • Manuscript states: n=12 per group
  • Data shows: n=11 for control group
  • Implication: This affects the statistical power and validity of all control group comparisons. The paper should have explained any subject exclusions.

2. Unit Conversion Error (Open Field - Total Distance)

  • Manuscript reports: 2456 ± 234 cm (control), 1834 ± 187 cm (SD)
  • Data shows: 24.43 ± 1.8 meters (control), 18.38 ± 1.1 meters (SD)
  • Issue: Values off by factor of 100 - data stored in meters but reported as centimeters
  • Why this matters: This type of error suggests inadequate data checking, which raises questions about other results

3. Inappropriate Statistical Test (Corticosterone)

  • Issue: Used unpaired t-test for before/after measurements from same mice
  • Should use: Paired t-test accounting for baseline values
  • Manuscript p-value: 0.003
  • Correct paired test: p<0.001
  • Implication: The effect is actually stronger than reported, but the methodological choice shows limited statistical understanding

4. P-value Precision Errors

  • Target quadrant time: Reports p=0.004, actual p=0.0001
  • Day 5 latency: Reports p=0.02, actual p=0.026
  • Why this matters: Exact p-values matter for meta-analyses and understanding effect strength

5. Methods Description Inconsistency

  • Methods state "unpaired t-tests for between-group comparisons"
  • Problem: Corticosterone data are paired samples (baseline and final from same mice)
  • This suggests either unclear writing or misunderstanding of their own analysis

View your statistical audit workbook

4. Follow up prompts

Continue the conversation with Claude to refine, expand, or explore further.

Go beyond numbers and check the figures

Verify that visual representations match the underlying data. Claude compares graphs, charts, and tables to raw data values to catch misrepresentations or errors.

Check that all bar heights, error bars, and data points in Figure 2 match the actual data values. Show me any discrepancies.

Learn what to watch for next time

Claude can explain which red flags are worth investigating when you're reading papers without access to raw data - like methodological inconsistencies, suspiciously round numbers, or statistical choices that don't match study designs.

Based on what we found here, teach me what warning signs I should look for when reading other papers in my field. What patterns suggest I should be skeptical, even when I can't verify the raw data?

Draft reviewer comments

Frame statistical or methodological issues constructively so authors understand what needs fixing without getting defensive. Claude can help balance specificity with encouragement.

Turn these statistical problems into helpful reviewer comments that are clear about what needs correcting but encouraging about how to fix it.

5. Tricks, tips, and troubleshooting

Start where you already have domain expertise

You'll quickly grasp the best practices for working with Claude by verifying papers in your field, as your expertise will help you discern what is plausible. When Claude flags an issue, your domain knowledge helps you judge whether it's a real error or a misunderstanding of field-specific practice. Conversely, when Claude says everything checks out, you can assess whether it tested the right assumptions.

Open the actual Excel file

The preview in chat shows structure, but the real workbook contains working formulas, conditional formatting that highlights issues, dropdown filters for exploring results, and detailed calculation notes. Download and open the file to see how verification works and to learn techniques you can apply when checking other papers.

6. Ready to try for yourself?

Upload any paper with its supplementary data files, describe why you're examining it ("I'm considering citing this extensively" or "these results seem surprising and I want to understand them better"), and let Claude help you build the critical analysis skills that strengthen your research.