Loading

Visualize the mechanism behind an explanation mid-chat

Claude builds an interactive visual inline as you talk through the problem — shaped to the specific question you're asking, with controls you manipulate and buttons that drill deeper. Useful when a concept has moving parts text can't show.

15 minEducationClaude
Loading

1. Describe the task

Claude can build a visual as part of its answer — a diagram, a chart, something interactive — built for the question you asked and woven into the explanation around it. You drag things, click into what's still unclear, and Claude builds the next one in response. It triggers on its own when a visual would help; you can also ask for one directly. Rather than a full artifact, the diagram streams in where the text would have been, and the conversation keeps going.

Here a student knows a planet speeds up near the sun but not why. Claude builds an animated trade-off they can run themselves, with buttons to go deeper into whatever's still fuzzy.

I'm learning orbital mechanics and I understand that the planet speeds up when it's close to the sun and slows down when it's far. But I don't understand why that trade-off exists. Why can't it just go fast the whole time? Help me understand with a well crafted, interactive, dynamic visualization.

2. Give Claude context

No files needed — the prompt carries it. Stating what you already know tells Claude where not to start; naming what isn't clicking tells it what to build around.

Required context

Nothing to upload.

3. What Claude creates

Claude builds three linked views of the same mechanism tied to one slider — the trade-off runs in all three at once. The slider hands you the variable. Drag it and the answer to "why can't it just go fast" shows itself: the energy bar pins the total, so speed and distance trade against each other.

Claude's response with an interactive orbit visualization: an elliptical orbit showing equal-area sectors at aphelion and perihelion, a Kepler's second law note, gravity well and energy budget panels, an orbit eccentricity slider, and buttons for angular momentum, escape velocity, and changing orbits

4. Follow up prompts

Continue the conversation with Claude to refine, expand, or explore further.

Click a button in the visual to go deeper

The buttons at the bottom of the visual send follow-up prompts — click one and a second visual streams in below, built around that narrower question. The first stays; you scroll between them.

Explain angular momentum conservation in orbits — why does the planet sweep equal areas in equal times?

Ask Claude to redraw it with one thing changed

Name a change and Claude redraws — same three panels, different input, so you see what holds and what shifts.

Would this same speed-distance trade-off work for a comet with a really eccentric orbit? Rebuild the same visual with that orbit instead and show me what changes.

Ask Claude to turn the explainer into a quiz

Claude builds a quiz using the same three panels — it asks what happens at different points in the orbit, you answer, it tells you what you got right.

Quiz me on what this animation shows. Ask me what happens at different points in the orbit and tell me if I've got the trade-off right.

5. Tricks, tips, and troubleshooting

How you word your prompt shapes what you get

Words like "interactive," "let me adjust," or "something I can play with" steer Claude toward sliders and controls; a plainer description tends to get a static image. The prompt above uses "interactive, dynamic visualization" — that phrasing is what gets a mechanism you can run. If what comes back is cramped, asking Claude to clean up the formatting usually fixes it next turn.

Tell Claude what you already understand

Mentioning what you already understand tells Claude what to skip — more of the visual ends up on the part that's unclear. One line does it: the student above already knows the planet speeds up; what they want is the why, and that's what gets animated.

What to do with the visual next

Hover over the visual for options. Copy as image drops it into your notes next to the concept. Save as Artifact keeps the interactive version if you'd reopen the sliders later. Or ask Claude to write up what clicked — you get a paragraph to edit into your notes.

6. Ready to try for yourself?

Try it on whatever concept isn't clicking — say where you're stuck and let Claude build something to watch. Hover over what Claude drew for options: copy an image for your notes, or save it as an Artifact if it's worth keeping past the conversation.