A support team can spend less time watching the escalations channel for the urgent one. Claude Tag can assess and route a message when it arrives, and @-mention a person only for a P1.
With your ticketing tool connected, give Claude Tag that job as a standing responsibility(opens in new tab). With proactive replies(opens in new tab) on for the channel, Claude triages each escalation without being tagged. It matches the escalation to earlier tickets and tags the team that owns it. It also drafts a first response for an agent to send. Anyone in the channel can correct a severity or an owner, or change when Claude alerts a person.
Set up
What to ask Claude, and what it does
Send this once in your escalations channel. From then on, Claude sets a severity and an owner on each new escalation, in its thread, whether or not anyone tags it. Say that only a P1 should mention a person, and add your severity levels, owners and P1 contact if the channel's history does not already show them.
Here are Claude's replies to four escalations posted one Tuesday, shown together. Each went in its own escalation's thread:
Claude mentioned Zoe because three related reports made this a P1. It tagged the account team because the instruction says to tag the team that owns it. It flagged the likely duplicate and left the merge to an agent. The drafted replies are for an agent to send.
Before merging tickets or sending a reply, open the ticket Claude matched and read the draft.
Follow ups
Correct a severity or owner, and have Claude remember it for the channel
Claude fixes a severity or owner from a reply in the thread, such as a reply that ESC-4472 is a P2 because the customer cannot onboard a new team. It remembers the correction for the channel when asked (channel memory(opens in new tab)):
Tell Claude when to mention you
Claude mentions people only when your instructions say to. Whoever receives the P1 pages can reply under any of Claude's posts and ask to be mentioned only when a decision is needed (decisions that come back to you(opens in new tab)). Zoe receives the P1 pages here, so she replies under one of Claude's posts:
Ask for the queue at any time
Claude can summarize what was posted over any period and which escalations still need a person. Replace "host-side" with the kind of escalation your team takes first.
Have Claude reply only when tagged
With Respond automatically off, escalations reach Claude only when someone tags Claude in their thread, until anyone in the channel turns it back on (quiet the whole channel(opens in new tab)).
Tips
Let Claude draft, and have a person send
Claude can write a customer reply but does not send it. Each draft waits in the escalation's thread until an agent reviews it and sends it from your support tool.
Related resources
- Learn more in the Introduction to Claude Tag(opens in new tab) course.
- Get started with Claude Tag(opens in new tab): add @Claude to a channel and see what it can read there.
- Triage requests(opens in new tab): the Claude Tag docs page this use case is based on.