Loading

Prep call look-ahead

Agendas and context for every meeting next week.

10 minClaude Cowork
Loading

Set up

Try a plugin

The Productivity plugin ships with /start and other personal-planning skills as a starting point, already structured to walk a calendar and gather context per event. If your admin manages plugins and it's not available yet, skip this step. The prompt below works without it.

ProductivitySkills for inbox sweeps, daily rundowns, meeting prep, and decision logs
Add
/startWalk next week's calendar and write a context-and-agenda brief per meeting
Open in Claude
/task-managementTrack the prep tasks and owners that fall out of the week-ahead
Open in Claude

Connect your tools

Claude is more powerful when it works directly with your systems. You control permissions and access. Learn about tool access.

Add a connector for each tool you want Claude to use.

Set your working folder

Create a Week-of-<date> folder and point Claude at it. The week-ahead doc, each meeting's agenda, and any prep notes you add through the week land there together. If you run this every week, create a project from the parent folder so your agenda format and prep preferences stay attached.

Planning / Week-of-2026-04-27
week-ahead.mdApr 26, 20269 KB
staff-meeting-agenda.docxApr 26, 202614 KB
open-items-carryover.mdApr 24, 20262 KB
In Cowork’s chat bar:Planning / Week-of-2026-04-27

The prompt

Copy this into Claude

Look at my calendar for next week. For each meeting, pull the context: the last time we met, related Slack threads, attached or mentioned docs, and open items I owe them. Draft a one-paragraph agenda for each and flag the three I most need to prep for. Write it all to a single week-ahead doc for Sunday night.

Planning / Week-of-2026-04-27

Why this works

Source

List the sources to pull from. Listing "last time we met, related Slack threads, attached docs, open items I owe" tells Claude exactly which sources to chase per meeting, so the brief is grounded rather than generic.

Prompt

Ask which ones matter most. "Flag the three I most need to prep for" makes Claude commit to a priority call instead of treating every meeting as equal weight.

Prompt

Ask for one combined output. "Write it all to a single week-ahead doc" gives you something you can read top to bottom on Sunday instead of clicking through a folder of files.

Source

Send output to a folder you'll reuse. The Week-of folder is where the briefing, the agendas, and your own notes accumulate through the week, so Friday's retro can read straight from it.

Get a better draft

Practice

Add an example to match. Drop an example you like into the folder and Claude matches your structure and voice.

Practice

Ask it to flag uncertainty. Add "flag anything you're not confident about" so you know where to look first when you review the draft.

Make Claude work for you

A plugin skill is a starting point. Customize it with your own practices and expertise, or save what you've done as a skill of your own. A few minutes of conversation and it runs with your standards from then on.

Make what we've done in this task so far into a skill, or edit the /start skill with my feedback.

Planning

Make it repeatable

Run it every Sunday at 5pm

The briefing should be waiting before the week starts. Ask Claude to set up a scheduled task, or open Scheduled in the sidebar, and the customized skill runs every Sunday afternoon and writes to a fresh Week-of folder.

Set up a scheduled task: run /start every Sunday at 5:00pm, create a Week-of-<next-monday> folder under Planning, and write the week-ahead doc and per-meeting agendas there.

Planning
Scheduled taskActive
Week-ahead chief of staff

Runs /start against Calendar, Slack, Gmail, and Drive and writes the briefing and agendas to a new Week-of folder.

Every Sunday at 5:00pmOpen in Claude

Share with your teammates

Your customized /start now carries your skip list, your prep tiers, and your agenda format. Share it so your directs and your EA produce briefings in the same shape, and anyone covering for you walks into Monday with the same context you would.

Going forward