When you need to assemble a weekly status, most of it is already written down somewhere. The decisions are in the week's threads, and the open items are in the tracker. The work is collecting them and checking the threads against the tracker.
With Claude Tag in the team's channel and the tracker connected, set up a routine(opens in new tab). Claude does that gathering on a schedule and posts the draft in the channel. There, anyone on the team can reply to correct it(opens in new tab) before the project lead forwards it on.
Set up
What to ask Claude, and what it does
Send this once in your team's channel. Every week after that, Claude posts a digest built from the channel's threads and the tickets and pull requests linked in them. Set the day, time zone and sections your team wants. You can add more sources later with another message, such as another channel or the week's merged pull requests.
Claude posts the digest every Friday until someone in the channel changes or pauses the routine.
Before you forward the post, open the ticket behind anything listed as still open and confirm its state.
Follow ups
Tailor Claude's response in any specific way you need
Anyone in the channel can reply under the post to correct it or to ask Claude to watch one item, and Claude includes that in the next digest (reply in the thread to steer(opens in new tab)). To learn more on effectively applying and managing agents like Claude Tag with your team, visit our Introduction to Claude Tag(opens in new tab) course.
Add another channel or tool to what the digest reads
Anyone in the channel can change what a routine covers by describing the change, and Claude applies it from the next run (manage standing work(opens in new tab)).
See the channel's routines
Claude lists a channel's routines when asked, with the day and time it scheduled for each. Check those times to confirm the time zone.
Stop the weekly digest
Anyone in the channel can stop a routine by naming it, and one message sets it up again later.
Related resources
- Learn more in the Introduction to Claude Tag(opens in new tab) course.
- Get started with Claude Tag(opens in new tab): add @Claude to a channel and see what it can read there.
- Set up routines(opens in new tab): the Claude Tag docs page this use case is based on.