Loading

Work through grant options in chat

Claude plots every funder in one view — odds, award, deadline, effort — and you filter, test scenarios, ask for a prioritization, narrow down together. For decisions where no single sort order shows the full picture.

15 minResearchClaude.ai
Loading

1. Describe the task

Some decisions have more dimensions than any one view can show — every sort order surfaces one thing and hides the rest. You ask Claude in chat, and the chart appears as part of its answer with all the tradeoffs visible at once. You work through it together, filtering and testing scenarios until a shortlist takes shape.

Here a researcher has a long list and needs to decide which few to write. Claude plots them on a risk-reward scatter with filters that narrow chart and table together, and buttons that turn the picture into a ranked shortlist.

I'm planning grant submissions for next year and there are a lot of funders to choose between. Can you show me the tradeoffs in a way I can actually see — like, which ones are long shots for big money versus safer bets for smaller awards? Flag anything with a deadline coming up soon.

2. Give Claude context

If you have a spreadsheet with amounts, rough success rates, and deadlines, attach it. If not, describe the landscape and Claude can populate from what it knows about the major programs.

Required context

Nothing strictly required. For a chart grounded in your actual pipeline, attach the sheet.

3. What Claude creates

Claude folds four spreadsheet columns into position, size, and color on one chart — so all the tradeoffs are in view at once. Long shots cluster upper-left, safe bets lower-right, and the distance between those corners is where your strategy sits. The expected-value card at the top is the one number that accounts for realism, and the gap between that and the raw total tells you how much of your list is lottery tickets.

4. Follow up prompts

Continue the conversation with Claude to refine, expand, or explore further.

Click a point on the chart to see the full profile

Click any point on the chart and Claude expands it below — the chart stays, the profile opens beneath.

The NSF CAREER dot — open it up. Deadline, page limits, what makes an application competitive.

Ask Claude to write a schedule from the chart

Claude writes a week-by-week schedule using the deadlines from the chart, with start dates calculated backward from each submission date.

Turn the next-90-days grants into a submission timeline. Work backwards from each deadline and tell me when to start each one.

Tell Claude what's changed and it redraws the chart

Claude redraws the chart with your update — the submitted grant moves to in-progress, the remaining dots re-rank.

I submitted the R03 yesterday. Redraw with that one marked as in-progress and re-rank what's left.

5. Tricks, tips, and troubleshooting

How you word your prompt shapes what you get

"Long shots for big money versus safer bets" names the tension directly — that's what gets a chart where the tradeoff is spatial, with every dimension visible at once. Works on any decision where you're holding several variables: staffing, roadmap priority, anything that doesn't sort cleanly by one column.

Check the visual against your own understanding

Ran this without a sheet, so Claude filled in the numbers? The success rates are roughly right for major federal mechanisms, less certain for foundations that don't publish. The chart shows the shape of the decision; the program page confirms any single dot before you write the application.

What to do with the visual next

Save as Artifact lets you come back mid-season — submit one, tell Claude, redraw with the new landscape. Or ask Claude to turn the deadlines into a schedule you keep. The chart is a working surface you return to as the season goes.

6. Ready to try for yourself?

Try it on the decision you've been re-sorting — describe the tradeoffs you're trying to hold at once, and let Claude give the decision a shape. Hover over the chart for options: copy an image, or save it as an Artifact if you want to revisit.